---
title: Claude Platform release notes
url: https://platform.claude.com/docs/en/release-notes/overview
description: Updates to the Claude Platform, including the Claude API, client SDKs, and the Claude Console.
---

The Claude Platform release notes list changes to the Claude API, the client SDKs, and the Claude Console, newest first.

<Tip>
  For release notes on Claude Apps, see the [Release notes for Claude Apps in the Claude Help Center](https://support.claude.com/en/articles/12138966-release-notes).

  For updates to Claude Code, see the [complete CHANGELOG.md](https://github.com/anthropics/claude-code/blob/main/CHANGELOG.md) in the `claude-code` repository.
</Tip>

### January 7, 2027

* By default, API keys can no longer perform [sensitive actions](https://platform.claude.com/docs/en/manage-claude/sensitive-actions), such as inviting members, in a Claude Console organization. Use an [access token](https://platform.claude.com/docs/en/manage-claude/admin-api-keys#get-a-token-with-the-org-admin-scope) instead. To keep existing scripts working, we turned on a setting that [lets API keys perform sensitive actions](https://platform.claude.com/docs/en/manage-claude/sensitive-actions#allow-api-keys) for most organizations whose keys recently did so. Ask an admin to check it, because it also lets API keys manage admins.
* The Admin API can now [manage admins](https://platform.claude.com/docs/en/manage-claude/sensitive-actions#manage-admins) in most Claude Console organizations. If a script syncs your members from another system, check what it sends for your admins: requests to remove them or change their role used to fail and can now succeed.
* Git-synced updates to member-owned plugins can now wait for their content scan while the member keeps the version they have. The change reaches organizations gradually. Update any [Plugins API](https://platform.claude.com/docs/en/manage-claude/plugins-api) code that treats the newest version as served or looks for failed updates in the plugin’s scan result. See [Versions and the served version](https://platform.claude.com/docs/en/manage-claude/plugins-api#versions-and-the-served-version).

### January 5, 2027

* iOS and macOS apps that use [App Attest](https://platform.claude.com/docs/en/manage-claude/app-attest) can now call Claude Opus 5.6 and Claude Fable models. These models require 30-day data retention. If your app uses one, check your App Store privacy details. See [Models and data retention](https://platform.claude.com/docs/en/manage-claude/app-attest#models-and-data-retention).
* The Compliance API’s user preferences endpoint, which is in beta, now withholds some members’ saved instructions. The change affects some members who were part of a domain claim or started moving their personal account’s data into an organization. Affected members appear to have no instructions, even if they save new ones later. See [Withheld instructions](https://platform.claude.com/docs/en/manage-claude/compliance-org-data#withheld-instructions).

### January 4, 2027

* [Server-side fallback](https://platform.claude.com/docs/en/build-with-claude/refusals-and-fallback/server-side-fallback) no longer retries a `general_harms` or `reasoning_extraction` refusal on any model, even when you name fallback models. After these refusals, a [fallback credit token](https://platform.claude.com/docs/en/build-with-claude/fallback-credit/redemption#categories-with-extra-conditions) can’t continue the response, and the API returns no [resumption token](https://platform.claude.com/docs/en/build-with-claude/resumption-refusals#retry-on-another-model). [Refusal categories](https://platform.claude.com/docs/en/build-with-claude/refusals-and-fallback/reference/categories#handling-by-category) says how to handle each.

### December 28, 2026

* The Compliance API’s generated-file download and metadata endpoints now accept every ID in a chat message’s `generated_files` array. Until December 11, 2026, a bug made them reject IDs that start with `claude_file_` with a 400 `Invalid claude_gen_file_id format` error. As a result, an export could miss files. If you got this error, retry those IDs. If you didn’t keep the IDs, export the chats again and download any files you’re missing. Integrations that send these IDs to the file endpoints don’t need to change. See [Retrieve files and artifacts](https://platform.claude.com/docs/en/manage-claude/compliance-content-data#retrieve-files-and-artifacts).

### December 22, 2026

* Claude Enterprise cost and usage reports can now have `null` in `model`, `product`, and `context_window`. This applies to data from November 1, 2026 (UTC), in the [Usage and Cost Analytics API](https://platform.claude.com/docs/en/manage-claude/usage-cost-analytics-api) and the [Claude Enterprise Analytics API](https://platform.claude.com/docs/en/manage-claude/analytics-api). Update your integration to accept these values. See [Working with the API](https://platform.claude.com/docs/en/manage-claude/analytics-api#working-with-the-api).
* These reports now show some costs during the month instead of after it closes. They aren’t new charges. November and December 2026 totals can be higher than in reports that you saved earlier. Request both months again and replace your saved rows.
* The [Claude Tag API](https://platform.claude.com/docs/en/manage-claude/claude-tag-api) can now manage a Claude Tag Bundle’s service credentials and allowed or blocked domains. The endpoints are in beta for Claude Enterprise organizations and require the `experimental-claude-tag-2026-10-21` beta header. Existing Enterprise Admin API keys with the `write:claude_tag` scope can make these changes. See [Manage a Claude Tag Bundle’s credentials](https://platform.claude.com/docs/en/manage-claude/claude-tag-api/credentials) and [Manage a Claude Tag Bundle’s domains](https://platform.claude.com/docs/en/manage-claude/claude-tag-api/domains).
* We’ve launched Resumable Messages in beta with the `resumption-2026-10-08` beta header. A response that stops at `max_tokens`, at the server timeout, or with `pause_turn` can return a resumption token. The client can send the complete blocks back with the token, and Claude continues from where it stopped. See [Resumable Messages](https://platform.claude.com/docs/en/build-with-claude/resumption).

### December 21, 2026

* We’ve launched **[Claude Opus 5.6](https://platform.claude.com/docs/en/models/opus-5-6/overview)** (`claude-opus-5-6`), built for long-running agentic coding and knowledge work. It costs $4 USD per MTok of input and $20 USD per MTok of output. The model is available on the Claude API, [Amazon Bedrock (`bedrock-runtime`)](https://platform.claude.com/docs/en/build-with-claude/claude-on-amazon-bedrock-legacy), [Claude Platform on AWS](https://platform.claude.com/docs/en/build-with-claude/claude-platform-on-aws), [Claude Models on Google Cloud (Anthropic managed)](https://platform.claude.com/docs/en/build-with-claude/claude-models-on-google-cloud/anthropic-managed), [Claude Models on Google Cloud (Google managed)](https://platform.claude.com/docs/en/build-with-claude/claude-models-on-google-cloud/google-managed), and [Claude in Microsoft Foundry](https://platform.claude.com/docs/en/build-with-claude/claude-in-microsoft-foundry). To get started, see [What’s new in Claude Opus 5.6](https://platform.claude.com/docs/en/models/opus-5-6/whats-new-opus-5-6) and [Prompting Claude Opus 5.6](https://platform.claude.com/docs/en/build-with-claude/prompt-engineering/prompting-claude-opus-5-6).
* Claude Opus 5.6 requires 30-day data retention unless your organization is eligible to use it with zero data retention (ZDR). If you use ZDR or a cloud platform, [check that you meet the data retention requirement](https://platform.claude.com/docs/en/models/opus-5-6/migration-guide#data-retention).
* Code written for Claude Opus 5.5 can break on Claude Opus 5.6, for example, if it edits a conversation’s system prompt, tools, or earlier messages. On the new model, [thinking summaries arrive after the reasoning ends](https://platform.claude.com/docs/en/build-with-claude/thinking/reference/blocks#summaries-that-dont-stream), so if you show them live, add another progress indicator. Before you switch, work through the [Claude Opus 5.6 migration checklist](https://platform.claude.com/docs/en/models/opus-5-6/migration-guide#migration-checklist).
* We’ve launched **[Claude Sonnet 5.6](https://platform.claude.com/docs/en/models/sonnet-5-6/overview)** (`claude-sonnet-5-6`), built for well-scoped coding, agent, and enterprise workloads. It costs $2 USD per MTok of input and $10 USD per MTok of output. The model is available on the Claude API, [Amazon Bedrock (`bedrock-runtime`)](https://platform.claude.com/docs/en/build-with-claude/claude-on-amazon-bedrock-legacy), [Claude Platform on AWS](https://platform.claude.com/docs/en/build-with-claude/claude-platform-on-aws), [Claude Models on Google Cloud (Anthropic managed)](https://platform.claude.com/docs/en/build-with-claude/claude-models-on-google-cloud/anthropic-managed), [Claude Models on Google Cloud (Google managed)](https://platform.claude.com/docs/en/build-with-claude/claude-models-on-google-cloud/google-managed), and [Claude in Microsoft Foundry](https://platform.claude.com/docs/en/build-with-claude/claude-in-microsoft-foundry). To get started, see [What’s new in Claude Sonnet 5.6](https://platform.claude.com/docs/en/models/sonnet-5-6/whats-new-sonnet-5-6) and [Prompting Claude Sonnet 5.6](https://platform.claude.com/docs/en/build-with-claude/prompt-engineering/prompting-claude-sonnet-5-6).
* On Claude Sonnet 5.6, thinking is always on and the default [effort](https://platform.claude.com/docs/en/build-with-claude/effort) is `medium`. If you rely on Claude Sonnet 5.5’s `high` default, test several levels and set one explicitly.
* Code written for Claude Sonnet 5.5 can break on Claude Sonnet 5.6, for example, if it turns thinking off or edits a conversation’s system prompt, tools, or earlier messages. On the new model, [thinking summaries arrive after the reasoning ends](https://platform.claude.com/docs/en/build-with-claude/thinking/reference/blocks#summaries-that-dont-stream), so if you show them live, add another progress indicator. Before you switch, work through the [Claude Sonnet 5.6 migration checklist](https://platform.claude.com/docs/en/models/sonnet-5-6/migration-guide#migration-checklist).
* In rare cases on models later than Claude 5.5, a response with [structured outputs](https://platform.claude.com/docs/en/build-with-claude/structured-outputs) or [strict tool calls](https://platform.claude.com/docs/en/agents-and-tools/tool-use/strict-tool-use) can stop with the new stop reason [`schema_enforcement_failed`](https://platform.claude.com/docs/en/build-with-claude/handling-stop-reasons#schema-enforcement-failed). It means that the output didn’t match your schema. Before you switch models, handle this stop reason in your code, update your SDK, and see [Troubleshooting structured outputs](https://platform.claude.com/docs/en/build-with-claude/structured-outputs/troubleshooting) and [Nonstandard keywords](https://platform.claude.com/docs/en/build-with-claude/structured-outputs/schema-rules#schema-keywords).
* Claude Enterprise organizations can now use the Admin API to read which members took which [Claude Academy](https://academy.claude.com) courses and who completed them. The endpoint takes an Enterprise Admin API key with the `read:academy` scope. It isn’t available to organizations with HIPAA readiness enabled. See [Read Claude Academy enrollments with the Admin API](https://platform.claude.com/docs/en/manage-claude/academy-enrollments).
* On [Claude Models on Google Cloud (Anthropic managed)](https://platform.claude.com/docs/en/build-with-claude/claude-models-on-google-cloud/anthropic-managed), we’ve launched [fast mode](https://platform.claude.com/docs/en/build-with-claude/fast-mode) for Claude Opus 5.6. To get faster output at [premium pricing](https://platform.claude.com/docs/en/about-claude/pricing#fast-mode-pricing), set `speed: "fast"`.
* On [Claude Models on Google Cloud (Google managed)](https://platform.claude.com/docs/en/build-with-claude/claude-models-on-google-cloud/google-managed), we’ve launched [fast mode](https://platform.claude.com/docs/en/build-with-claude/fast-mode) for Claude Opus 5.6. To get faster output at premium pricing, set `speed: "fast"` on a Messages API request. [Google Cloud sets the prices](https://platform.claude.com/docs/en/about-claude/pricing#cloud-platform-pricing).
* We’ve launched [thinking titles](https://platform.claude.com/docs/en/build-with-claude/thinking/titles) in beta on Claude 4 and later models. These short status lines show your users what Claude is working on while it thinks. To get them in place of the thinking summary, set `thinking.display` to `"titles"` on a streaming request with the `thinking-display-titles-2026-12-01` beta header.

### December 18, 2026

* We’ve launched images from MCP tools in beta for the MCP connector. With the `mcp-client-2026-11-21` beta header, Claude receives the images that a tool returns, and the response includes them in the `mcp_tool_result` block. See [Get images from MCP tools](https://platform.claude.com/docs/en/agents-and-tools/mcp-connector#mcp-tool-images).
* The TLS certificates for the Claude API, Claude Console, and claude.ai are changing to P-384 keys. Most clients need no changes. If your client or proxy uses TLS 1.2 without P-384, enable TLS 1.3 (recommended) or P-384 now. The Claude API will require TLS 1.3 in the future. If you pin our certificates, check your pins. See [TLS handshake errors](https://platform.claude.com/docs/en/api/errors#tls-handshake-errors).
* Git-synced updates to organization-owned plugins can now wait for their content scan while members keep the version they have. The change reaches organizations gradually. Update any [Plugins API](https://platform.claude.com/docs/en/manage-claude/plugins-api) code that treats the newest version as served. See [Versions and the served version](https://platform.claude.com/docs/en/manage-claude/plugins-api#versions-and-the-served-version).
* For Claude Enterprise organizations, some Claude Science plugin use now counts under the `science` product instead of `chat`, `cowork`, or `chat_cowork_unified`. This applies to the [Usage and Cost Analytics API](https://platform.claude.com/docs/en/manage-claude/usage-cost-analytics-api) and the usage and cost reports of the [Claude Enterprise Analytics API](https://platform.claude.com/docs/en/manage-claude/analytics-api). Earlier usage doesn’t move. If your [product filter](https://platform.claude.com/docs/en/api/beta/organization/analytics/usage/list) lists any of those three, add `science`, which also covers the Claude Science app.

### December 17, 2026

* Approved companies can now offer [Enterprise Frontier Safeguards](https://platform.claude.com/docs/en/manage-claude/enterprise-frontier-safeguards/overview) (EFS) to their own eligible customers. Offering EFS is in beta. See [Offer Enterprise Frontier Safeguards to your customers](https://platform.claude.com/docs/en/manage-claude/enterprise-frontier-safeguards/platforms) and the [platforms where it’s available](https://platform.claude.com/docs/en/manage-claude/enterprise-frontier-safeguards/platforms#feature-availability).

### December 16, 2026

* [OpenTelemetry export](https://platform.claude.com/docs/en/manage-claude/opentelemetry) is out of beta, and the telemetry destinations API no longer requires the `telemetry-destinations-2026-08-11` beta header. See [Migrate from the beta](https://platform.claude.com/docs/en/manage-claude/opentelemetry/api#moving-from-the-beta).
* In the Compliance API [Activity Feed](https://platform.claude.com/docs/en/manage-claude/compliance-activity-feed), `platform_telemetry_destination_created` and `platform_telemetry_destination_updated` activities now record only the scheme, host, and any port of each destination URL, such as `https://collector.example.com`. Activities recorded before this change keep the whole URL.
* We’ve launched support for [signing in with Claude](https://platform.claude.com/docs/en/manage-claude/oauth-apps/sign-in-with-claude) in beta. Your users can sign up or sign in with their Claude account from your connector, app, or website.
* You can now create an app for signing in with Claude in the Claude Console without requesting access. Test it with up to 10 test users, and then publish it for review. See [Set up and publish your sign-in app](https://platform.claude.com/docs/en/manage-claude/oauth-apps/sign-in-with-claude-setup).
* [API tracing](https://platform.claude.com/docs/en/manage-claude/opentelemetry/api) now covers the [advisor tool](https://platform.claude.com/docs/en/agents-and-tools/tool-use/advisor-tool)’s calls to its model. Each call has an [`anthropic.model_request`](https://platform.claude.com/docs/en/api/opentelemetry/spans#anthropic-model-request) span with the advisor’s model and token usage.
* [API tracing](https://platform.claude.com/docs/en/manage-claude/opentelemetry/api) now covers compactions in Managed Agents sessions. A compaction’s model and token usage are now on the spans for its model requests, so update any queries that read them from the compaction span. See [`anthropic.compaction`](https://platform.claude.com/docs/en/api/opentelemetry/spans#anthropic-compaction).
* We’ve launched the [Rust SDK](https://platform.claude.com/docs/en/cli-sdks-libraries/sdks/rust) in public beta. You can call the Claude API from Rust with typed requests and responses, streaming, structured outputs, retries, pagination, and OpenTelemetry tracing. To install it from [crates.io](https://crates.io/crates/anthropic), run `cargo add anthropic`. You can authenticate with an API key, [Workload Identity Federation](https://platform.claude.com/docs/en/manage-claude/workload-identity-federation), or an `ant` CLI profile. The SDK also works with Amazon Bedrock, Claude Platform on AWS, Claude Models on Google Cloud (Anthropic managed and Google managed), and Microsoft Foundry. Until version 1.0, minor releases can include breaking changes.
* The Usage and Cost Analytics API can now break down usage and cost by tag, such as a cost code, across projects and the chats and sessions outside them. This is in beta for eligible Claude Enterprise organizations. See [Include chat and session tags in a report](https://platform.claude.com/docs/en/manage-claude/usage-cost-analytics-api/projects-and-project-tags/chat-and-session-tags).

### December 15, 2026

* The Claude API has started to reject more calls from Claude Managed Agents cloud sandboxes with `limited` network access, such as calls with another organization’s API key or token. The errors reach sandboxes in stages. For the calls and how to move them, see [Claude API restrictions in limited sandboxes](https://platform.claude.com/docs/en/managed-agents/limited-sandbox-api-calls).
* [API tracing](https://platform.claude.com/docs/en/manage-claude/opentelemetry/api) is now available on [Claude Models on Google Cloud (Anthropic managed)](https://platform.claude.com/docs/en/build-with-claude/claude-models-on-google-cloud/anthropic-managed). With the `roles/claude.admin` role, add an OpenTelemetry destination in the Claude Console or with the Admin API, and the API exports spans for your requests to it. See [OpenTelemetry tracing for the Claude API](https://platform.claude.com/docs/en/manage-claude/opentelemetry).
* [API tracing](https://platform.claude.com/docs/en/manage-claude/opentelemetry/api) now covers requests to the [OpenAI-compatible endpoint](https://platform.claude.com/docs/en/cli-sdks-libraries/libraries/openai-sdk), `POST /v1/chat/completions`, with an [`anthropic.chat.completions.create`](https://platform.claude.com/docs/en/api/opentelemetry/spans#anthropic-chat-completions-create) span. A destination set to [Full content](https://platform.claude.com/docs/en/manage-claude/opentelemetry#choose-a-content-mode) also receives these requests’ prompts and responses.
* [API tracing](https://platform.claude.com/docs/en/manage-claude/opentelemetry/api) now covers the requests and notifications that the API sends to your MCP servers, such as `initialize`, `tools/list`, and `tools/call`. Each one has an [MCP client span](https://platform.claude.com/docs/en/api/opentelemetry/spans#mcp-client-spans) on the Messages API and in Managed Agents sessions. The `traceparent` that your server receives references that span.
* The latest [Terraform provider](https://platform.claude.com/docs/en/cli-sdks-libraries/sdks/terraform) release includes breaking changes: some arguments and attributes are now objects. Setting one as a string stops `terraform plan`. Comparing one with a string gives no error and can make Terraform change, destroy, or create resources. See the [provider’s changelog](https://github.com/anthropics/terraform-provider-anthropic/blob/main/CHANGELOG.md) for the full list and the steps.

### December 14, 2026

* The [Plugins API](https://platform.claude.com/docs/en/manage-claude/plugins-api) is out of beta and no longer requires the `ce-plugins-2026-09-01` beta header. A request without the header must include a valid `anthropic-version` header. Its response has `content_scan.reason` values with underscores in place of hyphens, such as `credential_exposure` for `credential-exposure`. SDK and `ant` CLI releases that send the header get hyphens, so check code that compares these values before you upgrade. Claude Enterprise organizations can use the API to inventory their plugins, publish new versions from their own pipelines, and control who can use each plugin.

### December 11, 2026

* The [Compliance API](https://platform.claude.com/docs/en/manage-claude/compliance-api) can delete projects in the new projects experience and their files. Deleting such a project also deletes its remote sessions, which can affect chats that continue in them. Export what you must keep first. See [Delete a project or file in the new projects experience](https://platform.claude.com/docs/en/manage-claude/compliance-content-data#delete-a-project-or-file-in-the-new-projects-experience).

### December 10, 2026

* You can now use the Admin API to manage the project tags that classify your Claude Enterprise organization’s usage and cost. List your tag keys, add values to a tag key’s list, and set the tags on claude.ai projects from your own systems. The Admin API for project tags is in beta. See [Classify Claude Enterprise usage and cost with project tags](https://platform.claude.com/docs/en/manage-claude/project-tags).
* The API emits [`anthropic.messages.create`](https://platform.claude.com/docs/en/api/opentelemetry/spans#anthropic-messages-create-in-a-message-batch) spans for the requests in a [Message Batch](https://platform.claude.com/docs/en/build-with-claude/batch-processing) when it processes them. A large batch can send many spans. With Full content, these spans include the requests’ prompts and replies. To turn off these spans for a batch, send its create request with a `traceparent` header with the sampled flag off.
* You can now break down usage and cost by claude.ai project and project tag in the Usage and Cost Analytics API. This is in beta for Claude Enterprise organizations with access to project tags. See [Report usage and cost by project and project tag](https://platform.claude.com/docs/en/manage-claude/usage-cost-analytics-api/projects-and-project-tags).

### December 9, 2026

* We’ve added permission policies to custom tools in Claude Managed Agents. Use `auto` to have the server check each call or `always_ask` to approve each one yourself. In your application, run only the calls that are allowed. API responses now show `always_allow` on custom tools with no policy, so [update `ant`](https://platform.claude.com/docs/en/cli-sdks-libraries/cli/quickstart#installation) before your next `ant apply`. See [Custom tools](https://platform.claude.com/docs/en/managed-agents/permission-policies#custom-tools).
* You can now read and replace the IP allowlist of your Claude Console or Claude Enterprise (claude.ai) organization with the Admin API. This capability is in beta. See [Manage the IP allowlist with the Admin API](https://platform.claude.com/docs/en/manage-claude/ip-allowlist-api) for the credentials, the beta header, and the limits.
* We’ve launched [async tools](https://platform.claude.com/docs/en/agents-and-tools/tool-use/async-tools) on the Messages API. Your application can now answer a slow tool call right away with a `tool_result` block whose `status` is `"running"`. Claude keeps working, and you send the tool’s result when it’s ready. Declare the new wait tool in `tools`, and Claude calls it when it has nothing else to do or say until a result arrives. See [API support for async tools](https://platform.claude.com/docs/en/agents-and-tools/tool-use/async-tools#availability-feature-support) for the platforms and models that support them. To check a model in code on the Claude API, read its `capabilities.async_tools.supported` value from the [Models API](https://platform.claude.com/docs/en/api/models/list). To get the types, update to the [latest version of the SDK](https://platform.claude.com/docs/en/cli-sdks-libraries/overview#latest-versions).
* A Compliance Access Key with the `read:compliance_org_data` scope can now read your organization’s connectors and connector requests through the Admin API’s Connectors API. The Connectors API is in beta for Claude Enterprise organizations. The [Activity Feed](https://platform.claude.com/docs/en/manage-claude/compliance-activity-feed) records the approvals, denials, and blocks that Enterprise Admin API keys make. See [Read connectors and connector requests](https://platform.claude.com/docs/en/manage-claude/compliance-org-data#read-connectors-and-connector-requests).
* The Compliance API [Activity Feed](https://platform.claude.com/docs/en/manage-claude/compliance-activity-feed) now shows the Microsoft Purview sensitivity labels (MIP labels) of files that members upload to a chat or project. The file metadata and chat messages endpoints can return the labels of files in chats too. Labels are in beta for Claude Enterprise organizations. See [Microsoft Purview sensitivity labels (MIP labels)](https://platform.claude.com/docs/en/manage-claude/compliance-content-data#sensitivity-labels).
* We’ve launched async tools in beta for Claude Managed Agents. With async tools, the agent can keep working and respond to your messages while its tool calls run. To turn them on, set `async_tools` to `{"type": "enabled"}` when you create a session. Async tools change how your client answers tool calls, so read [Async tools in Claude Managed Agents](https://platform.claude.com/docs/en/managed-agents/async-tools) first.
* API keys from the Claude Console, including Admin API keys, can now only view and test telemetry destinations. To add, change, disable, or delete one, use the Console, sign in to the `ant` CLI as an admin, or use a service account’s `org:admin` token. With a sign-in or a token, leave `ANTHROPIC_API_KEY` unset. See [Admin API and CLI](https://platform.claude.com/docs/en/manage-claude/opentelemetry/api#admin-api-and-cli).
* Security center is out of beta for Claude Enterprise organizations. See [Security posture in the Compliance API](https://platform.claude.com/docs/en/manage-claude/compliance-security-posture/overview).
* You can now [pause an agent](https://platform.claude.com/docs/en/managed-agents/self-hosted/pause-an-agent) in self-hosted Claude Managed Agents. One request interrupts the agent’s running sessions and refuses new work until you unpause the agent. Some work can continue during a pause.
* We’ve added [workload authorization grants](https://platform.claude.com/docs/en/managed-agents/self-hosted/workload-authorization-grants) in beta to self-hosted Claude Managed Agents, as part of agent identity. Your server can get an OAuth access token for each agent, in place of a token that you supply. Agents can then call MCP servers that an authorization server protects.

### December 8, 2026

* [Centralized Management](https://support.claude.com/en/articles/18232924-get-started-with-centralized-management) is out of beta. Once your parent organization is enrolled and includes a Claude Enterprise organization, you can create Admin API keys at admin.claude.com that work across all its organizations. New Admin API keys from claude.ai and the Claude Console cover one organization. Existing keys keep their access. See [Keys under Centralized Management](https://platform.claude.com/docs/en/manage-claude/admin-api-keys#keys-under-centralized-management).
* Compliance API keys restricted to one organization can read more of the [Activity Feed](https://platform.claude.com/docs/en/manage-claude/compliance-activity-feed). They return sign-ins, sign-outs, and changes to the parent organization’s security settings. The change reaches parent organizations gradually. Keys for the parent organization return the same activities as before. A page can hold fewer than `limit` activities, so keep paging until `has_more` is `false`. See [Activities copied to each organization](https://platform.claude.com/docs/en/manage-claude/compliance-activity-feed#activities-copied-to-each-organization).
* We’ve launched [workload authorization grants](https://platform.claude.com/docs/en/managed-agents/workload-authorization-grants) in beta for Claude Managed Agents on the Claude API, as part of agent identity. An agent can call an OAuth-protected MCP server as itself, with no secret for you to store. To use them, [request access](https://claude.com/form/workload-authorization-grants).

### December 4, 2026

* [File checks](https://platform.claude.com/docs/en/manage-claude/inference-hooks-file-checks) for Inference hooks are in beta for Claude Enterprise organizations. Your AI security server can allow or deny some files that members upload on claude.ai before they’re stored.

### December 3, 2026

* The [Claude Tag API](https://platform.claude.com/docs/en/manage-claude/claude-tag-api) can now read and replace the GitHub repositories and the plugins in an Access bundle. The endpoints are in beta for Claude Enterprise organizations, with the `experimental-claude-tag-2026-10-21` beta header. See [Manage a Claude Tag Bundle’s repositories](https://platform.claude.com/docs/en/manage-claude/claude-tag-bundle-repositories) and [Manage a Claude Tag Bundle’s plugins](https://platform.claude.com/docs/en/manage-claude/claude-tag-bundle-plugins).
* The Compliance API’s [remote session list](https://platform.claude.com/docs/en/manage-claude/compliance-sessions#retrieve-remote-sessions) can now return only the sessions with activity since a given time: use `order_by=updated_at` with `updated_at.gte` or `updated_at.gt`. See [Poll for sessions with new activity](https://platform.claude.com/docs/en/manage-claude/compliance-sessions#poll-for-sessions-with-new-activity).
* We’ve launched the [Terraform provider](https://platform.claude.com/docs/en/cli-sdks-libraries/sdks/terraform) in beta, so you can manage Claude Platform resources as code. It manages organization resources, such as workspaces, service accounts, Workload Identity Federation issuers, and federation rules. It also manages Claude Managed Agents resources, such as agents, environments, vaults, and skills. On [Claude Models on Google Cloud (Anthropic managed)](https://platform.claude.com/docs/en/cli-sdks-libraries/sdks/terraform/authentication#claude-models-on-google-cloud-anthropic-managed) and [Claude Platform on AWS](https://platform.claude.com/docs/en/cli-sdks-libraries/sdks/terraform/authentication#claude-platform-on-aws), you can manage [many of these resources](https://platform.claude.com/docs/en/cli-sdks-libraries/sdks/terraform/behavior#resources-on-each-cloud-platform). On [Claude Managed Agents on Amazon Bedrock](https://platform.claude.com/docs/en/cli-sdks-libraries/sdks/terraform/authentication#claude-managed-agents-on-amazon-bedrock), you can manage agents, memory stores, and memories. Install it from the Terraform Registry with the source address `anthropics/anthropic`.

### December 1, 2026

* We’ve launched [Claude Managed Agents](https://platform.claude.com/docs/en/managed-agents/overview) in beta on Amazon Bedrock. AWS operates it and bills your usage, and AWS IAM controls access. See [Claude Managed Agents for Amazon Bedrock](https://platform.claude.com/docs/en/managed-agents/amazon-bedrock).

### November 30, 2026

* The [Claude Enterprise Analytics API](https://platform.claude.com/docs/en/manage-claude/analytics-api) now reports daily usage of the new projects experience, in beta for Claude Enterprise organizations, at `GET /v1/organizations/analytics/projects`. The classic project usage endpoint reports classic projects only. See [How metrics are defined](https://platform.claude.com/docs/en/manage-claude/analytics-api#how-metrics-are-defined).
* We’ve retired the Claude Sonnet 4.5 model (`claude-sonnet-4-5-20250929` and `claude-sonnet-4-5`) on the Claude API. All requests to this model on the Claude API will now return an error. We recommend upgrading to Claude Sonnet 5.5. To check which dates apply on other platforms, see [Model deprecations](https://platform.claude.com/docs/en/about-claude/model-deprecations).
* The [Compliance API](https://platform.claude.com/docs/en/manage-claude/compliance-api) now covers the new projects experience, in beta for Claude Enterprise organizations. The project endpoints return these projects with `is_coordinated` set to `true` and IDs that start with `chan_`, and the remote session endpoints return their sessions. A new `project_ids[]` filter on the remote session list returns the sessions of the projects that you name, and takes only these projects’ IDs. See [The new projects experience](https://platform.claude.com/docs/en/manage-claude/compliance-content-data#the-new-projects-experience).
* We’ve removed [fast mode](https://platform.claude.com/docs/en/build-with-claude/fast-mode) for Claude Opus 4.8. Requests to `claude-opus-4-8` with `speed: "fast"` now return an error. Claude Opus 4.8 itself remains available. To stay on it, remove `speed` from your requests to that model. To continue using fast mode, migrate to Claude Opus 5.5 and keep `speed: "fast"`. See [Availability of fast mode](https://platform.claude.com/docs/en/build-with-claude/fast-mode#feature-availability).
* In Claude Managed Agents, update each agent that sets `speed: "fast"` on Claude Opus 4.8 (see [Update semantics](https://platform.claude.com/docs/en/managed-agents/agent-setup#update-semantics)). To stay on that model, send a `model` object that leaves out `speed` and repeats the settings that you want to keep. The update creates a new agent version. To use that version, make the same changes as in [When a model is retired](https://platform.claude.com/docs/en/managed-agents/migration#when-a-model-is-retired).
* If your fast mode requests can fall back to Claude Opus 4.8, check that model’s fallback entry. [Fallback with fast mode](https://platform.claude.com/docs/en/build-with-claude/refusals-and-fallback/reference/fast-mode) says what to set for `speed` with server-side fallback and with the SDK middleware.

### November 24, 2026

* We’ve added the data controls API, in beta. It sets the Cloud Storage buckets and Cloud KMS keys that Enterprise Frontier Safeguards uses for your project on Google Cloud’s Agent Platform. Setting a key or bucket needs Anthropic’s approval. See [Set a project’s keys and buckets](https://platform.claude.com/docs/en/manage-claude/enterprise-frontier-safeguards/setup-google-cloud-agent-platform#set-a-projects-keys-and-buckets).

### November 23, 2026

* A fix is live for an undercount of web searches in the [List User Activity](https://platform.claude.com/docs/en/api/beta/organization/analytics/users/list) endpoint of the [Claude Enterprise Analytics API](https://platform.claude.com/docs/en/manage-claude/analytics-api). The top-level `web_search_count` did not count every search tool that Claude uses in chats, so it left out some searches. It now includes them, so it can be higher. Most of the added searches come from [Chat and Cowork unified](https://platform.claude.com/docs/en/manage-claude/analytics-api#how-metrics-are-defined).
* The web search fix applies to data for November 17, 2026 (UTC), and later, so counts that you already pulled for those days can change. It does not recount earlier days.
* A fix is live for an undercount in the [Get Connector Usage](https://platform.claude.com/docs/en/api/beta/organization/analytics/connectors/list) endpoint of the [Claude Enterprise Analytics API](https://platform.claude.com/docs/en/manage-claude/analytics-api). In chats that the [session counting change](https://platform.claude.com/docs/en/release-notes/overview#analytics-api-chat-session-counting) reached, `individual_auth_distinct_user_count` and `managed_auth_distinct_user_count` left out users who used a connector. For most organizations, these counts now include most of those users. They can be higher, and can show a number where they used to be `null`.
* The connector fix applies to data for November 19, 2026 (UTC), and later, so counts that you already pulled for those days can change. It does not recount earlier days.
* On November 24, 2026, a fix for an undercount of project activity in the [Claude Enterprise Analytics API](https://platform.claude.com/docs/en/manage-claude/analytics-api) will go live. The [Get Chat Project Usage](https://platform.claude.com/docs/en/api/beta/organization/analytics/apps/chat/projects/list) endpoint leaves out some messages in project chats. One example is messages sent after a chat moves into a Cowork cloud session. After the fix, it will count most of those messages. `message_count`, `distinct_conversation_count`, and `distinct_user_count` can then be higher, and more projects can appear in the results.
* The [List User Activity](https://platform.claude.com/docs/en/api/beta/organization/analytics/users/list) endpoint will change in the same way when you filter by `project_id`. `message_count` and `distinct_conversation_count` can be higher, `last_activity_date` can be later, and more users can appear. Without the filter, some of these messages count in `chat_cowork_unified_metrics.sessions.message_count`. So the chat `message_count` for a user can be higher with the filter than without it.
* The project fix will apply to data for November 20, 2026 (UTC), and later, so counts that you already pulled for those days can change. It does not recount earlier days.
* We announced the deprecation of the Claude Opus 4.5 model (`claude-opus-4-5-20251101` and `claude-opus-4-5`), with retirement on the Claude API scheduled for January 22, 2027. We recommend migrating to Claude Opus 5.5. To check which dates apply on other platforms, see [Model deprecations](https://platform.claude.com/docs/en/about-claude/model-deprecations).
* We’ve launched [Enterprise Frontier Safeguards](https://platform.claude.com/docs/en/manage-claude/enterprise-frontier-safeguards/overview) (EFS) in beta on Claude Platform, Claude Platform on AWS, and Claude Models on Google Cloud (Anthropic managed). EFS is Zero Data Retention (ZDR) for eligible organizations that use [Claude’s most capable models](https://platform.claude.com/docs/en/manage-claude/api-and-data-retention#model-specific-data-retention-requirements). Anthropic doesn’t retain your prompts and responses. Encrypted copies of them, called Sealed Safety Data, go to a bucket in your own cloud account. A workspace on Anthropic-managed storage isn’t on EFS, because Anthropic stores that workspace’s Sealed Safety Data. To get access, see [Setup guide](https://platform.claude.com/docs/en/manage-claude/enterprise-frontier-safeguards/setup-console).
* We’ve added two event types to [organization webhooks](https://platform.claude.com/docs/en/manage-claude/organization-webhooks#customer-owned-storage-events), which are in beta. We send `external_storage.failed` when a bucket that you use as [customer-owned storage](https://platform.claude.com/docs/en/manage-claude/enterprise-frontier-safeguards/customer-owned-storage) fails our daily check, and `external_storage.recovered` when it passes again.

### November 20, 2026

* The [Claude Enterprise Analytics API](https://platform.claude.com/docs/en/manage-claude/analytics-api) has a new rule for when a chat in [Chat and Cowork unified](https://platform.claude.com/docs/en/manage-claude/analytics-api#how-metrics-are-defined) counts as a session.

  * **New rule:** A session starts the first time on a UTC day that Claude successfully runs a Bash command, creates a file, or edits a file in the chat. It ends when that day ends.
  * **Previous rule:** A chat counted as a session after it moved into a Cowork cloud session (a sandbox where Claude runs code), including on later days. Uploading some types of files could cause that move.
  * **Rollout:** The change reaches chats gradually, and existing chats can change later than new ones. Until then, a chat follows the previous rule. Activity from before then is not recounted. The API does not show which rule a chat follows.

* In [List User Activity](https://platform.claude.com/docs/en/api/beta/organization/analytics/users/list), these counts can change. `chat` and `sessions` are the objects in `chat_cowork_unified_metrics`.

  * **Sessions:** `sessions.distinct_session_count` can be higher, or lower for some users.
  * **Messages:** They count in `chat` before the session starts and in `sessions` after. `message_count` can be higher or lower in each.
  * **Chats:** `chat.distinct_conversation_count` can be higher. A chat counts there on each day that it gets a message, even one that counts in `sessions`.
  * **Tool actions and file edits:** They count in `sessions` during the session. `action_count` and `file_edit_count` can be higher or lower.
  * **Connectors:** In most chats, `connectors_used_count` and `distinct_connectors_used_count` split the same way as messages. Added up across both objects, each can be higher or lower.
  * **Skills and plugins:** Their use counts in `sessions`, even on a day with no session.
  * **Artifacts:** Counts can move between `chat` and `sessions`.

* For chats that the change reached, the API does not get the names of some skills and plugins that Anthropic did not make, such as your own.

  * **List User Activity:** `distinct_skills_used_count` can leave out these skills. Added up across both objects, it can be lower.
  * **[Get Skill Usage](https://platform.claude.com/docs/en/api/beta/organization/analytics/skills/list):** Spend for these skills can leave out these chats. `estimated_overage_spend` can be lower, and `attributed_list_price` can be lower or `null`.
  * **[Get Plugin Usage](https://platform.claude.com/docs/en/api/beta/organization/analytics/plugins/list):** These plugins can appear under the `plugin_name` value `third-party`.

* In [Get Connector Usage](https://platform.claude.com/docs/en/api/beta/organization/analytics/connectors/list), `individual_auth_distinct_user_count` and `managed_auth_distinct_user_count` can leave out some users of chats that the change reached, so they can be lower.

* Other counts from the connector, skill, and plugin usage endpoints can be higher or lower.

### November 17, 2026

* We’ve launched [Linked billing](https://platform.claude.com/docs/en/manage-claude/oauth-apps/linked-billing) in beta with the `user-profiles-billing-2026-10-01` beta header. Your customers can now pay for the Claude usage in your app through their own Claude organization. Once a customer links their organization, set `billing_policy` on each `/v1/messages` or `/v1/chat/completions` request to choose who pays. In the Claude Console, customers can set a spend cap for your app or unlink your app. Linked billing works for customers whose organization pays Anthropic directly for API usage.

### November 16, 2026

* Text generated by Claude Opus 4.6, Claude Opus 4.5, Claude Sonnet 4.5, and Claude Haiku 4.5 carries Anthropic’s text watermark on supported platforms. [How Claude marks AI-generated content](https://support.claude.com/en/articles/16266773-how-claude-marks-ai-generated-content) lists those platforms. If a request to one of these models sets `temperature`, `top_p`, or `top_k` to a non-default value, the text might not carry the watermark. See [Text watermark](https://platform.claude.com/docs/en/build-with-claude/text-watermark).
* We’ve added two event types to [organization webhooks](https://platform.claude.com/docs/en/manage-claude/organization-webhooks#encryption-key-events), which are in beta. We send `external_key.failed` when your key management service keeps refusing a customer-managed encryption key, and `external_key.recovered` when the key works again.

### November 13, 2026

* The Compliance API [Activity Feed](https://platform.claude.com/docs/en/manage-claude/compliance-activity-feed) no longer records activities that belong to a member’s account for every member. It records them only when the member’s email address is on a domain that your parent organization has verified. These activities include sign-outs, account deletions, and sign-ins by email link or social login. Activities recorded before this change stay in the feed, and SSO sign-ins are recorded as before. To record these activities for members on other domains, verify those domains. See [Activities that belong to an account](https://platform.claude.com/docs/en/manage-claude/compliance-activity-feed#activities-that-belong-to-an-account) for the full list and for how verifying a domain can affect SSO.

### November 12, 2026

* We’ve launched [self-hosted Claude Managed Agents](https://platform.claude.com/docs/en/managed-agents/self-hosted). You run the whole Managed Agents service, not only [self-hosted sandboxes](https://platform.claude.com/docs/en/managed-agents/self-hosted-sandboxes), on your own infrastructure, and you store agents, sessions, and session history there. The server sends model requests to the provider that you choose, which is Anthropic by default. To request access, contact your Anthropic account team.

### November 9, 2026

* We’ve launched **Claude Fable 5.2** (`claude-fable-5-2`) and **Claude Mythos 5.2** (`claude-mythos-5-2`), built for demanding reasoning and long-horizon agentic work. Claude Mythos 5.2 is available only to organizations verified through Anthropic’s verification programs, such as the [Cyber Verification Program](https://support.claude.com/en/articles/14604842). Both cost $8 USD per MTok of input and $40 USD per MTok of output. Claude Fable 5.2 is available on the Claude API, [Amazon Bedrock (`bedrock-runtime`)](https://platform.claude.com/docs/en/build-with-claude/claude-on-amazon-bedrock-legacy), [Claude Platform on AWS](https://platform.claude.com/docs/en/build-with-claude/claude-platform-on-aws), [Claude Models on Google Cloud (Anthropic managed)](https://platform.claude.com/docs/en/build-with-claude/claude-models-on-google-cloud/anthropic-managed), [Claude Models on Google Cloud (Google managed)](https://platform.claude.com/docs/en/build-with-claude/claude-models-on-google-cloud/google-managed), and [Claude in Microsoft Foundry](https://platform.claude.com/docs/en/build-with-claude/claude-in-microsoft-foundry). See [What’s new in Claude Fable 5.2](https://platform.claude.com/docs/en/models/fable-5-2/whats-new-fable-5-2), the [Claude Fable 5.2 and Claude Mythos 5.2 migration guide](https://platform.claude.com/docs/en/models/fable-5-2/migration-guide), and [Prompting Claude Fable 5.2](https://platform.claude.com/docs/en/build-with-claude/prompt-engineering/prompting-claude-fable-5-2).
* Four changes from Claude Fable 5.1 can break code on these models. With `prefix_mismatch_behavior` unset, a request that fails the [prefix check](https://platform.claude.com/docs/en/build-with-claude/preserved-thinking/prefix-checks#outcomes) gets a 400 error on every account. Before you switch, [check whether your code changes `system`, `tools`, or earlier messages](https://platform.claude.com/docs/en/models/fable-5-2/migration-guide#fable-5-2-preserved-thinking). No other model reads their thinking blocks, so the API [drops those blocks on a switch](https://platform.claude.com/docs/en/build-with-claude/preserved-thinking#switching-models), with no error. The earlier `computer_20251124` tool returns a 400 error everywhere except Amazon Bedrock, so [move to the computer use toolset](https://platform.claude.com/docs/en/agents-and-tools/tool-use/computer-use-tool#migrate-from-computer-20251124). As [advisor tool](https://platform.claude.com/docs/en/agents-and-tools/tool-use/advisor-tool#model-compatibility) executors, they accept only Claude Fable 5.2 or Claude Mythos 5.2 as the advisor, and any other advisor returns a 400 error.
* Thinking blocks from both models [work only in the account that produced them](https://platform.claude.com/docs/en/build-with-claude/preserved-thinking#account-bound-thinking) or in an account linked to it. Both models require [30-day data retention](https://platform.claude.com/docs/en/manage-claude/api-and-data-retention#model-specific-data-retention-requirements) and aren’t available under zero data retention unless expressly authorized by Anthropic.
* [Dreams](https://platform.claude.com/docs/en/managed-agents/dreams) (research preview) now supports Claude Fable 5.2. See [Supported models](https://platform.claude.com/docs/en/managed-agents/dreams#feature-availability).
* We’ve launched [fast mode](https://platform.claude.com/docs/en/build-with-claude/fast-mode) for [Claude Fable 5.2](https://platform.claude.com/docs/en/models/fable-5-2/overview) and [Claude Mythos 5.2](https://platform.claude.com/docs/en/models/mythos-5-2/overview): up to 2.5x faster output at [premium pricing](https://platform.claude.com/docs/en/about-claude/pricing#fast-mode-pricing). It’s available in Messages API requests on the Claude API, [Claude Models on Google Cloud (Anthropic managed)](https://platform.claude.com/docs/en/build-with-claude/claude-models-on-google-cloud/anthropic-managed), [Claude Models on Google Cloud (Google managed)](https://platform.claude.com/docs/en/build-with-claude/claude-models-on-google-cloud/google-managed), and Microsoft Foundry (as a [separate deployment](https://platform.claude.com/docs/en/build-with-claude/fast-mode#fast-mode-on-microsoft-foundry)).

### November 5, 2026

* The [Compliance API](https://platform.claude.com/docs/en/manage-claude/compliance-api) now includes Security posture data, in beta for Claude Enterprise organizations. The [Activity Feed](https://platform.claude.com/docs/en/manage-claude/compliance-activity-feed) records changes to attestations on the **Security posture** page in claude.ai **Organization settings**. The `GET /v1/compliance/organizations/{organization_id}/security_posture` endpoint returns an organization’s current Security posture results. See [Security posture in the Compliance API](https://platform.claude.com/docs/en/manage-claude/compliance-security-posture/overview).
* You can now set up an IP allowlist for your organization in the Claude Console, in beta. Requests to covered services from addresses not on your list are refused, which limits where a leaked API key can be used. Add IPv4 and IPv6 addresses or CIDR ranges, up to 1,000 per organization. See [IP allowlisting](https://platform.claude.com/docs/en/manage-claude/ip-allowlist) for what’s covered and how to set it up.
* You can now sign a member of your Claude Enterprise (claude.ai) organization out of Claude everywhere with the Admin API. This capability is in beta. See the [Admin API reference](https://platform.claude.com/docs/en/api/beta/organization). The member stays in the organization and can sign in again. See [Sign a member out everywhere](https://platform.claude.com/docs/en/manage-claude/user-management#sign-a-member-out-everywhere) for the beta header and what the request doesn’t end.

### November 4, 2026

* We’ve added [error codes](https://platform.claude.com/docs/en/api/errors#error-codes) to the SDK so you can handle one cause of an error without parsing the response body. Each API error now carries the API’s error code, message, and details, and each error code has its own exception class (in Go, a constant). To use error codes, update to the [latest version of the SDK](https://platform.claude.com/docs/en/cli-sdks-libraries/overview#latest-versions). See [Handle errors](https://platform.claude.com/docs/en/api/handle-errors).

### November 3, 2026

* Text generated by Claude Mythos 5, Claude Opus 4.7, and Claude Sonnet 4.6 carries Anthropic’s text watermark on the platforms listed in [How Claude marks AI-generated content](https://support.claude.com/en/articles/16266773-how-claude-marks-ai-generated-content). On Claude Sonnet 4.6, text generated for a request that sets `temperature`, `top_p`, or `top_k` to a non-default value might not carry it. See [Text watermark](https://platform.claude.com/docs/en/build-with-claude/text-watermark).

### November 2, 2026

* Long conversations and agent loops on the Messages API can now send smaller requests and get a lower time to first token with [message threads](https://platform.claude.com/docs/en/build-with-claude/message-threads), in beta with the `message-threads-2026-08-12` beta header. The API keeps the conversation on the server, so each later request sends only the new messages. A thread expires 5 minutes after its last request and is deleted no more than 1 hour after its last use. Message threads are available on the Claude API, [Claude Platform on AWS](https://platform.claude.com/docs/en/build-with-claude/claude-platform-on-aws), Claude Models on Google Cloud (Anthropic managed), and [Claude in Microsoft Foundry](https://platform.claude.com/docs/en/build-with-claude/claude-in-microsoft-foundry).

### October 30, 2026

* We’ve deprecated [fast mode](https://platform.claude.com/docs/en/build-with-claude/fast-mode) for Claude Opus 4.8, with removal on November 30, 2026. After removal, requests to `claude-opus-4-8` with `speed: "fast"` will return an error. To continue using fast mode, migrate to [Claude Opus 5.5](https://platform.claude.com/docs/en/models/opus-5-5/overview). Read more in [Fast mode model availability](https://platform.claude.com/docs/en/build-with-claude/fast-mode#supported-models).

### October 29, 2026

* We’ve launched the [Usage and Cost Analytics API](https://platform.claude.com/docs/en/manage-claude/usage-cost-analytics-api) in beta with the `analytics-usage-cost-2026-08-24` beta header. Its `/v1/organizations/analytics/usage` and `/v1/organizations/analytics/cost` endpoints report token usage and cost for Claude Console and Claude Enterprise organizations. You can filter and group results by dimensions such as model, workspace, API key, and the user or service account behind each request.
* The [Usage and Cost API](https://platform.claude.com/docs/en/manage-claude/usage-cost-api) is now a legacy API, and so are the `usage_report`, `cost_report`, `user_usage_report`, and `user_cost_report` endpoints of the [Claude Enterprise Analytics API](https://platform.claude.com/docs/en/manage-claude/analytics-api). All of them remain supported. To move an existing integration, see [Migrate from the Usage and Cost API](https://platform.claude.com/docs/en/manage-claude/usage-cost-analytics-api#migrate-from-usage-cost-api) or [Migrate from the Claude Enterprise usage and cost reports](https://platform.claude.com/docs/en/manage-claude/usage-cost-analytics-api#migrate-from-enterprise-analytics-reports).

### October 28, 2026

* We’ve raised the [maximum request size](https://platform.claude.com/docs/en/api/overview#request-size-limits) for the Messages API and the Token Counting API from 32 MB to 128 MB on the first-party Claude API.

### October 23, 2026

* The [Claude Tag API](https://platform.claude.com/docs/en/manage-claude/claude-tag-api) is available in beta for Claude Enterprise organizations with the `experimental-claude-tag-2026-10-21` beta header. Its `/v1/organizations/claude_tag/` endpoints read and change [Claude Tag](https://claude.com/docs/claude-tag/overview) settings on Slack channels and Slack workspaces, show which settings apply in a channel and where each comes from, and attach Access bundles. Call it with an Admin API key that your primary owner creates in claude.ai with the `read:claude_tag` or `write:claude_tag` scope. It is not available to Claude Platform (Claude Console) organizations.

### October 22, 2026

* We’ve launched [Claude Models on Google Cloud (Anthropic managed)](https://platform.claude.com/docs/en/build-with-claude/claude-models-on-google-cloud/anthropic-managed), the Claude API operated by Anthropic and reached through your Google Cloud project. Google Cloud IAM controls access. Google Cloud Marketplace handles billing.
* [Fast mode](https://platform.claude.com/docs/en/build-with-claude/fast-mode) is available for Claude Opus 5.5 on Claude Models on Google Cloud (Anthropic managed).

### October 21, 2026

* We’ve released API version `2026-10-21`. [Migrating to API version 2026-10-21](https://platform.claude.com/docs/en/api/migration-2026-10-21) shows how to upgrade.
* We’ve released new versions of the [client SDKs](https://platform.claude.com/docs/en/cli-sdks-libraries/overview) and the [`ant` CLI](https://platform.claude.com/docs/en/cli-sdks-libraries/cli/quickstart) that send API version `2026-10-21` by default: Python SDK 2.0.0, TypeScript SDK 1.0.0, C# SDK 13.0.0, Go SDK 2.0.0, Java SDK 3.0.0, PHP SDK 1.0.0, Ruby SDK 2.0.0, and `ant` CLI 2.0.0. See [Switch to 2026-10-21](https://platform.claude.com/docs/en/api/migration-2026-10-21#upgrade).
* The new SDK and CLI versions also have breaking changes that don’t depend on the API version, and they are licensed under Apache 2.0 instead of the MIT License. See [SDK and CLI changes](https://platform.claude.com/docs/en/api/migration-2026-10-21#sdk-changes).
* We’ve added the `enforcement_status` and `enforcement_actions` fields to [user profiles](https://platform.claude.com/docs/en/manage-claude/user-profiles), so you can see whether Anthropic has restricted or banned one of your end customers. To find the profiles that have an open restriction or ban, [list your profiles](https://platform.claude.com/docs/en/api/user_profiles/list) with the new `enforcement_status[]` filter. See [Check whether Anthropic has restricted or banned a profile](https://platform.claude.com/docs/en/manage-claude/user-profiles#check-whether-anthropic-has-restricted-or-banned-a-profile).

### October 20, 2026

* [Inference hooks](https://platform.claude.com/docs/en/manage-claude/inference-hooks) are out of beta for Claude Enterprise organizations.
* We’ve launched [user profiles](https://platform.claude.com/docs/en/manage-claude/user-profiles), so you can tell Anthropic which of your end customers each API request is for. If you operate a platform or gateway, or resell API access, a safety enforcement action can then apply to one end customer instead of your whole organization. The SDK and the `ant` CLI support the new [`/v1/user_profiles` endpoints](https://platform.claude.com/docs/en/api/user_profiles).
* We’ve added [organization webhooks](https://platform.claude.com/docs/en/manage-claude/organization-webhooks) to the [Admin API](https://platform.claude.com/docs/en/manage-claude/admin-api), in beta with the `webhooks-2026-10-07` beta header. Its [`/v1/organizations/webhooks` endpoints](https://platform.claude.com/docs/en/api/beta/organization/webhooks) register webhook endpoints for two event types: one for when Anthropic restricts or bans one of your organization’s user profiles, and one for when the restriction or ban ends. To request access, contact your Anthropic account team.
* Organization admins can now turn off web fetch for their organization on the [**Capabilities**](https://platform.claude.com/settings/capabilities) page of the Claude Console. With web fetch off, a Messages API request that includes the web fetch tool fails with a 400 error. In a Claude Managed Agents session, `web_fetch` calls return an error result to the agent instead. With web fetch on, admins can also set allowed or blocked domains for web fetch on the same page. See [How to use web fetch](https://platform.claude.com/docs/en/agents-and-tools/tool-use/web-fetch-tool#how-to-use-web-fetch) and [Domain filtering](https://platform.claude.com/docs/en/agents-and-tools/tool-use/server-tools#domain-filtering).
* In Claude Managed Agents, the [`web_fetch` tool](https://platform.claude.com/docs/en/managed-agents/tools#available-tools) now follows your organization’s web fetch domain restrictions set on the [**Capabilities**](https://platform.claude.com/settings/capabilities) page of the Claude Console. A URL, including one reached by a redirect, must pass both the organization’s list and the `allowed_domains` or `blocked_domains` list on the agent’s `web_fetch` tool. See [Restrict web search and web fetch domains](https://platform.claude.com/docs/en/managed-agents/tools-web-restrictions).
* In Claude Managed Agents, sessions follow your organization’s web search settings on the [**Capabilities**](https://platform.claude.com/settings/capabilities) page of the Claude Console: the **Allow web search** setting since October 6, and its web search domain restrictions since October 14. The agent receives only the search results that both the organization’s domain restrictions and the `allowed_domains` or `blocked_domains` list on the agent’s [`web_search` tool](https://platform.claude.com/docs/en/managed-agents/tools#available-tools) allow. See [Restrict web search and web fetch domains](https://platform.claude.com/docs/en/managed-agents/tools-web-restrictions).

### October 15, 2026

* We’ve added `capabilities.thinking.types.between_tools` to the [Models API](https://platform.claude.com/docs/en/api/models/list). `GET /v1/models` and `GET /v1/models/{model_id}` now report whether each model accepts `thinking: {type: "between_tools"}`, which turns off up-front thinking. See [Using the Models API](https://platform.claude.com/docs/en/models/overview#using-the-models-api).
* The [Compliance API](https://platform.claude.com/docs/en/manage-claude/compliance-api) now returns the text each organization member saved as **Instructions for Claude** in claude.ai and as **Global instructions** in Cowork, in beta for Claude Enterprise organizations. Call `GET /v1/compliance/organizations/{org_uuid}/user_preferences` with your existing Compliance Access Key and the `read:compliance_user_data` scope. See [List user preferences](https://platform.claude.com/docs/en/manage-claude/compliance-org-data#list-user-preferences).
* [Fast mode](https://platform.claude.com/docs/en/build-with-claude/fast-mode) is out of research preview for Claude Opus 5.5, and you no longer need to request access. Requests to Claude Opus 5.5 no longer require the `fast-mode-2026-02-01` beta header, and requests that still send it keep working. Claude Opus 5.5 now has a default fast mode rate limit in the Start, Build, and Scale usage tiers. Fast mode for Claude Opus 5 and Claude Opus 4.8 remains in research preview. Keep sending the beta header with fast mode requests to those models.
* [Fast mode](https://platform.claude.com/docs/en/build-with-claude/fast-mode) for Claude Opus 5.5 is now available on [Claude in Microsoft Foundry](https://platform.claude.com/docs/en/build-with-claude/claude-in-microsoft-foundry) for deployments hosted on Azure.

### October 14, 2026

* We’ve launched [OpenTelemetry export](https://platform.claude.com/docs/en/manage-claude/opentelemetry) in beta, so you can trace Messages API requests and Claude Managed Agents sessions in your observability platform. The Claude SDK emits spans in Python, TypeScript, C#, Go, Java, PHP, and Ruby. To get spans from the API, [add an OpenTelemetry destination](https://platform.claude.com/docs/en/manage-claude/opentelemetry/api#add-a-destination) in the Claude Console.
* Claude Managed Agents [scheduled deployments](https://platform.claude.com/docs/en/managed-agents/scheduled-deployments) are now [available on Claude Platform on AWS](https://platform.claude.com/docs/en/build-with-claude/claude-platform-on-aws#claude-managed-agents).

### October 9, 2026

* You can now let a Claude Managed Agents agent use [dynamic workflows](https://platform.claude.com/docs/en/managed-agents/multiagent-orchestration#dynamic-workflows), in beta with the `managed-agents-2026-04-01` beta header. For work with many pieces, such as reviewing hundreds of documents, the agent can write a workflow. A workflow is a program that runs many agents in phases and combines their results. The server runs it in the background as a workflow run. To [turn dynamic workflows on](https://platform.claude.com/docs/en/managed-agents/multiagent-orchestration#turn-on-dynamic-workflows), set the agent’s `multiagent` field to `{"type": "multiagent_20261001", "workflows": {"type": "enabled"}}`. To guide the agent, tell it in its system prompt when to start a run. Follow each run through `workflow_run.*` events on the session’s event stream. See [Workflow runs](https://platform.claude.com/docs/en/managed-agents/workflow-runs).

### October 8, 2026

* The [Compliance API](https://platform.claude.com/docs/en/manage-claude/compliance-api) chat endpoints now also return chats from the unified Claude experience, in beta for Claude Enterprise organizations, with your existing Compliance Access Key. See [Retrieve and delete chats, files, and projects](https://platform.claude.com/docs/en/manage-claude/compliance-content-data).
* The Compliance API can now download Claude Docs documents as Word files, in beta. See [Retrieve files and artifacts](https://platform.claude.com/docs/en/manage-claude/compliance-content-data#retrieve-files-and-artifacts).

### October 7, 2026

* We’ve lowered the price of prompt cache reads on Claude Sonnet 5.5 from $0.20 USD to $0.10 USD per million tokens: 0.05x the base input price instead of 0.1x. Cache writes and all other prices are unchanged. See [Prompt caching pricing](https://platform.claude.com/docs/en/about-claude/pricing#prompt-caching).
* We’ve launched **Claude Haiku 5.5** (`claude-haiku-5-5`), our most capable model tuned for high-volume and latency-sensitive work. It has a [1M token context window](https://platform.claude.com/docs/en/build-with-claude/context-windows), 128k max output tokens, and [adaptive thinking](https://platform.claude.com/docs/en/build-with-claude/thinking) with the [effort parameter](https://platform.claude.com/docs/en/build-with-claude/effort). It’s available on the Claude API, [Claude in Amazon Bedrock](https://platform.claude.com/docs/en/build-with-claude/claude-in-amazon-bedrock), [Claude Platform on AWS](https://platform.claude.com/docs/en/build-with-claude/claude-platform-on-aws), [Claude Models on Google Cloud (Google managed)](https://platform.claude.com/docs/en/build-with-claude/claude-models-on-google-cloud/google-managed), and [Claude in Microsoft Foundry](https://platform.claude.com/docs/en/build-with-claude/claude-in-microsoft-foundry). See [What’s new in Claude Haiku 5.5](https://platform.claude.com/docs/en/models/haiku-5-5/whats-new-haiku-5-5).
* Code written for Claude Haiku 4.5 can break on Claude Haiku 5.5. Manual extended thinking (`budget_tokens`), the sampling parameters `temperature`, `top_p`, and `top_k`, and assistant message prefill can each return a 400 error. `computer_20250124` also returns a 400 error: use the `computer_toolset_20260801` toolset on the Claude API and Google Cloud, or `computer_20251124` on Amazon Bedrock. A request that sends thinking blocks back after a change to `system`, `tools`, or earlier turns can also return a 400 error. Adaptive thinking is on by default, so a response can begin with `thinking` blocks, and their text is omitted unless you set `thinking.display` to `"summarized"`. Claude Haiku 5.5 also uses a tokenizer that produces more tokens for the same text. See the [Claude Haiku 5.5 migration guide](https://platform.claude.com/docs/en/models/haiku-5-5/migration-guide) for each change. For model-specific prompting patterns, see [Prompting Claude Haiku 5.5](https://platform.claude.com/docs/en/build-with-claude/prompt-engineering/prompting-claude-haiku-5-5).
* Python SDK 1.12.0 and TypeScript SDK 0.132.0 add classes, in beta, for the [browser use tool](https://platform.claude.com/docs/en/agents-and-tools/tool-use/browser-use-tool) and the [computer use tool](https://platform.claude.com/docs/en/agents-and-tools/tool-use/computer-use-tool). You subclass one and write one method per tool against your own browser or desktop automation. The SDK runs the tool loop, the URL and file policies you set for the browser, and your approval callback. See [Browser and computer use with the SDK toolsets](https://platform.claude.com/docs/en/agents-and-tools/tool-use/browser-use-sdk).
* Claude Max, Ultra, and Team plans now include monthly API credits. To learn how to claim them, see [API credits for Max, Ultra, and Team plans](https://platform.claude.com/docs/en/about-claude/api-credits-for-subscribers).
* In Claude Managed Agents, a cloud environment with `limited` networking now also applies its `allowed_hosts` to the `web_search` and `web_fetch` tools. A `web_fetch` call for a URL on a host that `allowed_hosts` does not match returns a `url_not_allowed` error result to the agent. `web_search` omits results from such hosts. When `allowed_hosts` lists no hosts, neither tool returns a page or a search result. `allow_package_managers` and `allow_mcp_servers` add no hosts for these tools. To let the tools reach a host, add it to `allowed_hosts`, which also opens it to the sandbox. `unrestricted` networking and self-hosted environments do not limit these tools. See [Environment networking](https://platform.claude.com/docs/en/managed-agents/environments#networking).
* With `limited` networking, creating a session fails with a 400 error when an enabled web tool’s `allowed_domains` has an entry not within `allowed_hosts`. So does a session update that adds such an entry. An `allowed_hosts` entry matches one exact host unless it starts with `*.`, so `docs.example.com` is not within `["example.com"]`. To fix the error, add the host to `allowed_hosts` or remove the entry from `allowed_domains`. See [Restrict web search and web fetch domains](https://platform.claude.com/docs/en/managed-agents/tools-web-restrictions).
* In Claude Managed Agents, the [`web_fetch` tool](https://platform.claude.com/docs/en/managed-agents/tools#available-tools) now fetches only URLs that have already appeared in the session, for example in the text of a user message, in a `web_search` result, or in a page that `web_fetch` returned earlier. This reduces the risk of data exfiltration. A URL that appears only in Claude’s own output, the agent’s system prompt, an attached document, or the output of a tool such as `bash`, `read`, or an MCP tool does not count: a `web_fetch` call for it returns a `url_not_in_prior_context` error result to the agent. To let the agent fetch a URL, send it in the text of a `user.message` event.

### October 6, 2026

* We’ve added `capabilities.server_tools` to the [Models API](https://platform.claude.com/docs/en/api/models/list). `GET /v1/models` and `GET /v1/models/{model_id}` now report whether each model accepts the web search and code execution tools. To check whether a model accepts the code execution tool, read `capabilities.server_tools.code_execution`. The top-level `capabilities.code_execution` reports whether code can call your request’s other tools. See [Using the Models API](https://platform.claude.com/docs/en/models/overview#using-the-models-api).

### October 5, 2026

* We’ve added `capabilities.thinking.types.disabled` to the [Models API](https://platform.claude.com/docs/en/api/models/list). `GET /v1/models` and `GET /v1/models/{model_id}` now report whether each model accepts `thinking: {type: "disabled"}`, which turns thinking off. See [Using the Models API](https://platform.claude.com/docs/en/models/overview#using-the-models-api).

### October 1, 2026

* We’ve added a `line` field to the [Models API](https://platform.claude.com/docs/en/api/models/list). `GET /v1/models` and `GET /v1/models/{model_id}` now return the model line each model belongs to. Claude Opus 4.5 and Claude Opus 4.6 both report `opus`, for example. Use `line` to group models without parsing their IDs. `line` is `null` for a model that belongs to no line. See [Using the Models API](https://platform.claude.com/docs/en/models/overview#using-the-models-api).
* [Dreams](https://platform.claude.com/docs/en/managed-agents/dreams) (research preview) now supports Claude Opus 5.5, Claude Fable 5.1, and Claude Sonnet 5.5. See [Supported models](https://platform.claude.com/docs/en/managed-agents/dreams#feature-availability).

### September 30, 2026

* In Python SDK 1.10.0, TypeScript SDK 0.130.0, C# SDK 12.52.0, Go SDK 1.77.0, Java SDK 2.67.0, PHP SDK 0.53.0, Ruby SDK 1.75.0, and version 1.37.0 of the `ant` CLI, the [Admin API](https://platform.claude.com/docs/en/manage-claude/admin-api) methods for organization info, members, invites, workspaces, API keys, rate limits, service accounts, workload identity federation, customer-managed encryption keys, and compliance settings are out of beta: call them under `client.organization` and `ant organization`. These releases also keep `client.beta.organization` and `ant beta:organization`.
* We announced the deprecation of the Claude Sonnet 4.5 model (`claude-sonnet-4-5-20250929`), with retirement on the Claude API scheduled for November 30, 2026. We recommend migrating to [Claude Sonnet 5.5](https://platform.claude.com/docs/en/models/sonnet-5-5/overview). Read more in [Model deprecations](https://platform.claude.com/docs/en/about-claude/model-deprecations).

### September 28, 2026

* We’ve launched **Claude Sonnet 5.5** (`claude-sonnet-5-5`). It’s available on the Claude API, [Claude in Amazon Bedrock](https://platform.claude.com/docs/en/build-with-claude/claude-in-amazon-bedrock), [Claude Platform on AWS](https://platform.claude.com/docs/en/build-with-claude/claude-platform-on-aws), [Claude Models on Google Cloud (Google managed)](https://platform.claude.com/docs/en/build-with-claude/claude-models-on-google-cloud/google-managed), and [Claude in Microsoft Foundry](https://platform.claude.com/docs/en/build-with-claude/claude-in-microsoft-foundry). For its context window, output limits, and prices, see the [Claude Sonnet 5.5 model page](https://platform.claude.com/docs/en/models/sonnet-5-5/overview).
* Code written for Claude Sonnet 5 can break on Claude Sonnet 5.5 in five ways. To turn off up-front thinking, send `thinking: {"type": "between_tools"}` instead of `"disabled"`, at `high` effort or below. Forced tool use (`tool_choice` types `any` and `tool`) returns a 400 error. Thinking blocks are tied to the model and the conversation. On the Claude API and Claude Models on Google Cloud (Google managed), the earlier `computer_20251124` computer use tool isn’t accepted. The advisor tool rejects Claude Opus 4.8, Claude Opus 4.7, and Claude Sonnet 5 as advisors. See [Claude Sonnet 5.5](https://platform.claude.com/docs/en/models/sonnet-5-5/overview) for specifications. For model-specific prompting patterns, see [Prompting Claude Sonnet 5.5](https://platform.claude.com/docs/en/build-with-claude/prompt-engineering/prompting-claude-sonnet-5-5).
* Thinking blocks that Claude Sonnet 5.5 produces work only in the account that produced them, or in an account linked to it. When another account sends one of these blocks, the API drops the block before the model sees it, and the request succeeds. Blocks from earlier models aren’t affected. See [Thinking blocks stay with the account that produced them](https://platform.claude.com/docs/en/build-with-claude/preserved-thinking#account-bound-thinking).
* The [Compliance API](https://platform.claude.com/docs/en/manage-claude/compliance-api) Activity Feed now records a `system_actor` on memory activities from Anthropic’s bulk migration off the [legacy memory experience](https://support.claude.com/en/articles/11817273). The actor’s `service` is `memory-migration`. These memory activities used to have a `user_actor` for the user who owns the memory. The change did not relabel activities that were already recorded. See [Understand the Activity object](https://platform.claude.com/docs/en/manage-claude/compliance-activity-feed#understand-the-activity-object).

### September 24, 2026

* We’re resuming billing for refusals that arrive before any output when `stop_details.category` is `"bio"`, `"frontier_llm"`, or `"reasoning_extraction"`, the categories where we measure low volumes of false positives. Mid-stream refusals were already billed. Refusals billed under this change are charged like any other request, at the rates of the model that ran it. Refusals before any output in other categories are still not billed, and fallback credit is unchanged. This change applies on all platforms. See [Refusals and fallback pricing](https://platform.claude.com/docs/en/build-with-claude/refusals-and-fallback/pricing).
* The [Compliance API](https://platform.claude.com/docs/en/manage-claude/compliance-api) local session endpoints are out of beta for Claude for Microsoft 365 sessions in Excel, PowerPoint, Word, and Outlook (`product_surface` values beginning with `office_agents`). See [Sessions on users’ machines](https://platform.claude.com/docs/en/manage-claude/compliance-sessions#retrieve-local-sessions).
* The [Compliance API](https://platform.claude.com/docs/en/manage-claude/compliance-api) [Activity Feed](https://platform.claude.com/docs/en/manage-claude/compliance-activity-feed) no longer returns file names, project document names, or artifact titles. The `filename` and `title` fields on file, project document, and artifact activities are now always empty or omitted, including on activities recorded before this change. To look up a name or title by the ID on the activity, use a Compliance Access Key with the `read:compliance_user_data` scope. See [Understand the Activity object](https://platform.claude.com/docs/en/manage-claude/compliance-activity-feed#understand-the-activity-object).

### September 23, 2026

* [Cache diagnostics](https://platform.claude.com/docs/en/build-with-claude/cache-diagnostics) is out of beta on the Claude API and no longer requires the `cache-diagnosis-2026-04-07` beta header. Include the `diagnostics` object on a Messages request to opt in; requests that still send the header work as before. Responses from `POST /v1/messages` now always include the `diagnostics` field, which is `null` when the request did not include the `diagnostics` object.

### September 22, 2026

* We’ve launched **Claude Opus 5.5** (`claude-opus-5-5`), a model for long-running agentic coding and knowledge work. It has a [1M token context window](https://platform.claude.com/docs/en/build-with-claude/context-windows), 128k max output tokens, and always-on [adaptive thinking](https://platform.claude.com/docs/en/build-with-claude/thinking), at $4 / $20 USD per MTok (Claude Opus 5 is $5 / $25 USD). Claude Opus 5.5 is available on the Claude API, [Claude in Amazon Bedrock](https://platform.claude.com/docs/en/build-with-claude/claude-in-amazon-bedrock), [Claude Platform on AWS](https://platform.claude.com/docs/en/build-with-claude/claude-platform-on-aws), [Claude Models on Google Cloud (Google managed)](https://platform.claude.com/docs/en/build-with-claude/claude-models-on-google-cloud/google-managed), and [Claude in Microsoft Foundry](https://platform.claude.com/docs/en/build-with-claude/claude-in-microsoft-foundry). See [Claude Opus 5.5](https://platform.claude.com/docs/en/models/opus-5-5/overview) for specifications.
* On Claude Opus 5.5, thinking can’t be disabled: `thinking: {"type": "disabled"}` and `thinking: {"type": "enabled", ...}` return a 400 error. Omit the `thinking` field and control thinking depth with the [effort parameter](https://platform.claude.com/docs/en/build-with-claude/effort). `tool_choice` types `any` and `tool` also return a 400 error, as on Claude Fable 5.1; use `auto` with [strict tool use](https://platform.claude.com/docs/en/agents-and-tools/tool-use/strict-tool-use). On the Claude API and Claude Models on Google Cloud (Google managed), [computer use](https://platform.claude.com/docs/en/agents-and-tools/tool-use/computer-use-tool) on this model requires the `computer_toolset_20260801` toolset. The earlier `computer_20251124` tool returns a 400 error there. On Amazon Bedrock, `computer_20251124` keeps working.
* [Fast mode](https://platform.claude.com/docs/en/build-with-claude/fast-mode) (research preview) is available for Claude Opus 5.5 on the Claude API.
* Tools can now be defined inside a [mid-conversation system message](https://platform.claude.com/docs/en/build-with-claude/mid-conversation-system-messages#define-tools-in-a-message-beta), in beta on the Claude API with the `inline-tools-2026-09-15` beta header. A `tool_addition` block can carry the tool’s full definition (`tool: {"type": "tool_definition", "definition": {...}}`), so you can add a tool, change its schema, or move a server tool to a newer version without editing `tools` or invalidating the prompt cache. The same header covers adding and removing tools by reference. With the MCP connector’s `mcp-client-2026-09-15` beta header as well, the definition can be an MCP toolset, and a response records each server’s fetched tool list in an `mcp_tool_listing` block, which pins that list when you send it back.

### September 18, 2026

* For [cache diagnostics](https://platform.claude.com/docs/en/build-with-claude/cache-diagnostics), a response to a request that sends the `cache-diagnosis-2026-04-07` beta header now always includes the `diagnostics` field. The field is `null` when the request did not include the `diagnostics` object. Previously the field was omitted in that case.
* The [Compliance API](https://platform.claude.com/docs/en/manage-claude/compliance-api) local session endpoints now also return transcripts of Claude in Chrome sessions (`product_surface` value `claude_in_chrome`), in beta for Claude Enterprise organizations, with your existing Compliance Access Key and the `read:compliance_user_data` scope. See [Sessions on users’ machines](https://platform.claude.com/docs/en/manage-claude/compliance-sessions#retrieve-local-sessions).

### September 14, 2026

* The Messages API can now [compact a conversation on demand](https://platform.claude.com/docs/en/build-with-claude/compaction-on-demand) on the Claude API, in beta with the `compact-2026-09-04` beta header. Send the top-level `compaction` parameter, and the API returns a signed `compaction` block that summarizes the messages you sent. On later requests, send that block first, in place of those messages. You choose when to compact, the request can run in the background, and you can keep recent turns word for word after the summary. On models with preserved thinking, the thinking in those kept turns can stay valid.
* With the `thinking-binding-controls-2026-08-01` beta header, `input_transformations` gains a second entry type, `thinking_mismatch_allowed`. It names a thinking block that failed the [prefix check](https://platform.claude.com/docs/en/build-with-claude/preserved-thinking/prefix-checks#prefix-check) but reached the model unchanged, because the API didn’t enforce the check on that request. Log these entries to find edits to `system`, `tools`, or earlier messages before you enforce the check with [`prefix_mismatch_behavior`](https://platform.claude.com/docs/en/build-with-claude/preserved-thinking/prefix-checks#preserved-thinking-controls). See [Watch production traffic](https://platform.claude.com/docs/en/build-with-claude/preserved-thinking/prefix-checks#watch-production-traffic).

### September 10, 2026

* Claude Managed Agents permission policies now include `auto`: the server evaluates each agent or MCP tool call and runs it, denies it, or pauses for your approval. `agent.tool_use` and `agent.mcp_tool_use` events report how each call was evaluated in an `evaluation` field alongside `evaluated_permission`. See [Let the server evaluate each call with `auto`](https://platform.claude.com/docs/en/managed-agents/permission-policies#let-the-server-evaluate-each-call-with-auto).
* Version 1.32.0 of the `ant` CLI adds `ant beta:sessions connect`, which attaches your terminal to a Claude Managed Agents session. You can follow the session live, send messages, and allow or deny tool calls that are waiting for approval. Pass `--web` to serve the Claude Console’s session viewer locally and open the session there instead. See [Connect to a Managed Agents session from your terminal](https://platform.claude.com/docs/en/cli-sdks-libraries/cli/sessions-connect).

### September 9, 2026

* For [cache diagnostics](https://platform.claude.com/docs/en/build-with-claude/cache-diagnostics), the API now stores a request’s fingerprint only when the request includes the `diagnostics` object. A request that sends only the `cache-diagnosis-2026-04-07` beta header is still accepted, but no fingerprint is stored. A later turn that points `previous_message_id` at it reports `previous_message_not_found`. Include `diagnostics` on every turn, with `"previous_message_id": null` on the first.

### September 3, 2026

* Version 1.30.0 of the `ant` CLI adds `ant apply`, which creates and updates agents, environments, skills, memory stores, and deployments from files in your repository. Describe each resource in a file, run `ant apply`, and approve the plan it prints. Commit the `claude-lock.json` lockfile it writes so that later runs, on your machine or in CI, update the same resources instead of creating new ones. See [Manage resources as code with ant apply](https://platform.claude.com/docs/en/cli-sdks-libraries/cli/apply).
* [Per-message effort](https://platform.claude.com/docs/en/build-with-claude/effort#change-effort-mid-conversation-beta) changes, in beta, are also available on [Google Cloud](https://platform.claude.com/docs/en/build-with-claude/claude-models-on-google-cloud/google-managed) for Claude Fable 5.1, Claude Mythos 5.1, and Claude Opus 5, with the same `mid-conversation-output-config-2026-07-01` beta header.

### September 1, 2026

* We’ve launched **Claude Fable 5.1** (`claude-fable-5-1`), the successor to Claude Fable 5 for long-running agentic coding, knowledge work, and research. For Project Glasswing participants, we’ve also launched **Claude Mythos 5.1** (`claude-mythos-5-1`). Both models support a [1M token context window](https://platform.claude.com/docs/en/build-with-claude/context-windows) by default, 128k max output tokens, and always-on [adaptive thinking](https://platform.claude.com/docs/en/build-with-claude/thinking). They cost $10 / $50 USD per MTok, the same as Claude Fable 5, with cache reads cut to $0.25 USD per MTok. Claude Fable 5.1 is available on the Claude API, [Claude in Amazon Bedrock](https://platform.claude.com/docs/en/build-with-claude/claude-in-amazon-bedrock), and [Claude Platform on AWS](https://platform.claude.com/docs/en/build-with-claude/claude-platform-on-aws). It’s also on [Claude Models on Google Cloud (Google managed)](https://platform.claude.com/docs/en/build-with-claude/claude-models-on-google-cloud/google-managed) and [Claude in Microsoft Foundry](https://platform.claude.com/docs/en/build-with-claude/claude-in-microsoft-foundry). See [Claude Fable 5.1](https://platform.claude.com/docs/en/models/fable-5-1/overview) for specifications.
* Prompt cache reads on Claude Fable 5.1 and Claude Mythos 5.1 cost $0.25 USD per million tokens: 0.025x the base input price, compared with 0.1x on other models. Cache writes are unchanged. See [Prompt caching pricing](https://platform.claude.com/docs/en/about-claude/pricing#prompt-caching).
* On Claude Fable 5.1 and Claude Mythos 5.1, `tool_choice` types `any` and `tool` aren’t supported and return a 400 error. `auto` and `none` are unchanged. To guarantee schema-conformant tool inputs, use [strict tool use](https://platform.claude.com/docs/en/agents-and-tools/tool-use/strict-tool-use) or [structured outputs](https://platform.claude.com/docs/en/build-with-claude/structured-outputs).
* Thinking blocks from Claude Fable 5.1 and Claude Mythos 5.1 are [preserved across turns](https://platform.claude.com/docs/en/build-with-claude/preserved-thinking) only for the model that produced them or a newer one. The API drops a block replayed to an earlier model. On Claude Fable 5.1, the API also [checks that nothing before a block has changed](https://platform.claude.com/docs/en/build-with-claude/preserved-thinking/prefix-checks#prefix-check). If `system`, `tools`, or an earlier message changed, replaying the block returns a 400 error for accounts that are new on or after August 31, 2026. On Claude Models on Google Cloud (Google managed) and Amazon Bedrock, that [goes by first use of any Claude model there](https://platform.claude.com/docs/en/build-with-claude/preserved-thinking/prefix-checks#outcomes). The `thinking-binding-controls-2026-08-01` beta header reports dropped blocks in an `input_transformations` response field. It also lets you [set `prefix_mismatch_behavior`](https://platform.claude.com/docs/en/build-with-claude/preserved-thinking/prefix-checks#preserved-thinking-controls) to reject or drop blocks that fail the check.
* Per-message effort changes are in beta on Claude Fable 5.1, Claude Mythos 5.1, and Claude Opus 5 on the Claude API. Add a `role: "system"` message with `output_config.effort` inside `messages` to change effort for later turns while preserving the prompt cache. Include the `mid-conversation-output-config-2026-07-01` beta header in your requests. See [Per-message effort](https://platform.claude.com/docs/en/build-with-claude/effort#change-effort-mid-conversation-beta).
* [Turn-scoped system messages](https://platform.claude.com/docs/en/build-with-claude/mid-conversation-system-messages#turn-scoped-system-messages) are in beta (`mid-conversation-system-clear-at-2026-08-21` header). Set `clear_at: "next_user_message"` on a mid-conversation `role: "system"` message and it renders for the current turn only, then stays in the history at no token cost. Per-turn reminders don’t accumulate and don’t invalidate the prompt cache or later thinking blocks.
* `thinking.display` accepts a third value, `"updates"`, in beta (`thinking-display-updates-2026-08-18` header). Reasoning comes back with an empty `thinking` field, as under `"omitted"`, and the short progress updates that Claude Fable 5.1, Claude Mythos 5.1, and Claude Fable 5 write between tool calls come back as text, at most one `thinking` block before a tool call. See [Progress updates](https://platform.claude.com/docs/en/build-with-claude/thinking/progress-updates).
* Text generated by Claude Fable 5.1 and Claude Mythos 5.1 carries Anthropic’s text watermark, and supported image, video, and audio files that Claude produces through the [code execution tool](https://platform.claude.com/docs/en/agents-and-tools/tool-use/code-execution-tool) carry C2PA Content Credentials when you retrieve them through the [Files API](https://platform.claude.com/docs/en/build-with-claude/files) on the Claude API. Marking requires no changes to your requests or response handling.
* Like Claude Fable 5, both models require 30-day data retention and aren’t available under zero data retention unless expressly authorized by Anthropic. See [Model-specific data retention requirements](https://platform.claude.com/docs/en/manage-claude/api-and-data-retention#model-specific-data-retention-requirements).
* The guides for the [Claude Enterprise endpoints of the Admin API](https://platform.claude.com/docs/en/api/beta/organization) ([user management](https://platform.claude.com/docs/en/manage-claude/user-management) and [spend limits](https://platform.claude.com/docs/en/manage-claude/spend-limits-api)), the [Claude Enterprise Analytics API](https://platform.claude.com/docs/en/manage-claude/analytics-api), and the [Compliance API](https://platform.claude.com/docs/en/manage-claude/compliance-api) now show the `anthropic-version` header; send it on every request to these endpoints, as in the rest of the Claude API. See [API versions](https://platform.claude.com/docs/en/api/versioning).

### August 27, 2026

* In Python SDK 1.2.0, TypeScript SDK 0.122.0, Go SDK 1.68.0, Java SDK 2.59.0, Ruby SDK 1.67.0, and C# SDK 12.44.0, `client.beta.files` and `client.beta.skills` no longer send the `files-api-2025-04-14` and `skills-2025-10-02` beta headers and return the same shapes as `client.files` and `client.skills`. With this change, `client.beta.skills.delete()` deletes a Skill together with all of its versions, and the beta Messages type `BetaSkill` (the container Skill reference) is renamed `BetaContainerSkill`. Requests that still send the beta headers keep receiving the beta shapes. See [Migrate from `files-api-2025-04-14`](https://platform.claude.com/docs/en/build-with-claude/files#migrate-from-files-api-2025-04-14) and [Migrate from `skills-2025-10-02`](https://platform.claude.com/docs/en/build-with-claude/skills-guide#migrate-from-skills-2025-10-02).
* You can now create **personal keys** and **service account keys** in the Claude Console. They act as you or as a [service account](https://platform.claude.com/docs/en/manage-claude/workload-identity-federation#service-accounts), with that account’s permissions. They stop working when you leave the organization or the service account is archived. These keys let organization admins more easily track usage for each account and ensure key usage is legitimate. You can scope one of these keys to a single workspace or to the organization. A key scoped to the organization [works on admin endpoints and in any workspace](https://platform.claude.com/docs/en/manage-claude/api-keys#select-a-workspace) where its account is a member and can use the API. Workspace API keys remain supported as a legacy option. See [Key types](https://platform.claude.com/docs/en/manage-claude/api-keys#key-types) on the Developer API keys page.

### August 26, 2026

* The [Compliance API](https://platform.claude.com/docs/en/manage-claude/compliance-api) session endpoints are out of beta for Cowork and Claude Code sessions. See [Retrieve session transcripts](https://platform.claude.com/docs/en/manage-claude/compliance-sessions).
* The [Compliance API](https://platform.claude.com/docs/en/manage-claude/compliance-api) local session endpoints now also return transcripts of Claude Science sessions (`product_surface` value `claude_science`) and Claude for Microsoft 365 sessions in Excel, PowerPoint, Word, and Outlook (`product_surface` values beginning with `office_agents`), in beta for Claude Enterprise organizations, with your existing Compliance Access Key and the `read:compliance_user_data` scope. See [Sessions on users’ machines](https://platform.claude.com/docs/en/manage-claude/compliance-sessions#retrieve-local-sessions).
* The [Admin API](https://platform.claude.com/docs/en/manage-claude/admin-api) is now available in the `ant` CLI and the Python, TypeScript, C#, Go, Java, PHP, and Ruby SDKs under `client.beta.organization`. They cover organization info, members, invites, workspaces and workspace members, API keys, rate limits, service accounts, workload identity federation issuers and rules, and customer-managed encryption keys. Usage and cost reports and the Claude Enterprise user-management and analytics endpoints remain curl-only. The CLI and SDKs read an Admin API key from `ANTHROPIC_API_KEY` or an `org:admin` OAuth token from `ANTHROPIC_AUTH_TOKEN`.

### August 20, 2026

* We’ve released **v1.0 of the [Python SDK](https://platform.claude.com/docs/en/cli-sdks-libraries/sdks/python)**. The SDK’s HTTP layer moves from `httpx` to [httpx2](https://httpx2.pydantic.dev), a maintained, API-compatible fork: build custom `http_client`, `Timeout`, and transport objects from `httpx2` (the `DefaultHttpxClient` helpers are unchanged), and call `httpx2.alias_httpx()` at startup if you rely on tracing or mocking libraries that patch `httpx`. v1.0 requires Python 3.10 or later and removes long-deprecated surface, including the legacy Text Completions API, the `temperature`, `top_p`, and `top_k` parameters on Messages methods, and the tool runner’s client-side `compaction_control`. On the async client, `.with_raw_response` results now need `await response.parse()`, and `AnthropicBedrock` now raises an error when no AWS region is configured instead of defaulting to `us-east-1`. See the [v1 migration guide](https://github.com/anthropics/anthropic-sdk-python/blob/main/MIGRATION.md) for every change with before-and-after snippets.
* The [computer use](https://platform.claude.com/docs/en/agents-and-tools/tool-use/computer-use-tool) and [browser use](https://platform.claude.com/docs/en/agents-and-tools/tool-use/browser-use-tool) toolsets (`computer_toolset_20260801` and `browser_toolset_20260801`) are now available on [Google Cloud](https://platform.claude.com/docs/en/build-with-claude/claude-models-on-google-cloud/google-managed) for Claude Fable 5, Claude Mythos 5, Claude Opus 5, Claude Sonnet 5, and Claude Opus 4.8. Requests use the same `tools` entries as on the Claude API.

### August 19, 2026

* The [computer use tool](https://platform.claude.com/docs/en/agents-and-tools/tool-use/computer-use-tool) is out of beta on the Claude API as the `computer_toolset_20260801` toolset: no beta header, batch actions (several actions in one turn), `zoom` enabled by default, and per-member configuration through `configs`. Earlier beta versions remain available. Upgrading an existing integration changes the request shape and tool handling; see [Migrate from `computer_20251124`](https://platform.claude.com/docs/en/agents-and-tools/tool-use/computer-use-tool#migrate-from-computer-20251124).
* We’ve launched the [browser use tool](https://platform.claude.com/docs/en/agents-and-tools/tool-use/browser-use-tool) (`browser_toolset_20260801`), a client toolset for driving a browser that your application hosts. It works inside a browser viewport rather than a whole desktop, reading the page itself (its accessibility tree, elements, forms, and tabs) and adding element references, form input, tab management, download reporting, and opt-in file upload on top of screenshot-and-click control.
* Both toolsets are available for Claude Fable 5, Claude Mythos 5, Claude Opus 5, Claude Sonnet 5, and Claude Opus 4.8 on the Claude API.
* The [Files API](https://platform.claude.com/docs/en/build-with-claude/files) is out of beta on the Claude API. Requests to the `/v1/files` endpoints, and Messages API requests that reference an uploaded file, no longer require the `files-api-2025-04-14` beta header. Requests sent without the header use the current response format: [file expiration](https://platform.claude.com/docs/en/build-with-claude/files#file-expiration) (set `expires_in_seconds` when you upload a file; file objects report `expires_at`), and `page` and `next_page` [pagination](https://platform.claude.com/docs/en/api/overview#pagination) plus an `ids[]` filter when you [list files](https://platform.claude.com/docs/en/build-with-claude/files#list-files). `/v1/files` requests that still send the beta header keep working and return the previous response format. To move an existing integration off the header, see [Migrate from `files-api-2025-04-14`](https://platform.claude.com/docs/en/build-with-claude/files#migrate-from-files-api-2025-04-14).
* [Agent Skills](https://platform.claude.com/docs/en/agents-and-tools/agent-skills/overview) and the Skills API (`/v1/skills`) are out of beta on the Claude API. Requests no longer require the `skills-2025-10-02` beta header, including Messages API requests that load Skills through the `container` parameter. Requests that still send the header continue to work unchanged. See [Using Agent Skills with the API](https://platform.claude.com/docs/en/build-with-claude/skills-guide). To move an existing integration off the header, see [Migrate from `skills-2025-10-02`](https://platform.claude.com/docs/en/build-with-claude/skills-guide#migrate-from-skills-2025-10-02).
* The [Admin API user-management endpoints](https://platform.claude.com/docs/en/api/beta/organization) for **Claude Enterprise** (claude.ai) organizations (members, invites, groups, and custom roles) are out of beta. The `anthropic-beta: ce-user-management-2026-07-13` header is no longer required on group and custom-role requests; requests that still send it are accepted unchanged. See [User management](https://platform.claude.com/docs/en/manage-claude/user-management).
* You can now restrict which sites a Claude Managed Agents agent’s `web_search` and `web_fetch` tools can reach. Set `allowed_domains` or `blocked_domains` on the tool’s entry in the `agent_toolset_20260401` `configs` array; `web_fetch` also accepts `max_content_tokens` and `web_search` accepts `user_location`. Each `configs` entry is identified by its `name` and typed by an optional `type`, and requests that pass only `name`, `enabled`, and `permission_policy` continue to work; in the typed SDKs, `configs` entries become [per-tool types](https://platform.claude.com/docs/en/managed-agents/tools#config-entry-types-in-the-sdks). See [Restrict web search and web fetch domains](https://platform.claude.com/docs/en/managed-agents/tools-web-restrictions).
* Claude Managed Agents sessions that run in a [self-hosted sandbox](https://platform.claude.com/docs/en/managed-agents/self-hosted-sandboxes) can now attach [memory stores](https://platform.claude.com/docs/en/managed-agents/memory). The Python, TypeScript, and Go SDK workers download each attached store into the sandbox at its `mount_path` and sync the agent’s changes back to the store. See [Memory stores in self-hosted sandboxes](https://platform.claude.com/docs/en/managed-agents/self-hosted-sandboxes-memory).
* The session viewer in the Claude Console has been redesigned with a timeline minimap, a transcript grouped by model request, and an Inspector panel for session details and cost, raw events, per-tool statistics, mounted resources, and per-thread activity. See [Inspect a session in the Console](https://platform.claude.com/docs/en/managed-agents/session-observability#inspect-a-session-in-the-console).

### August 18, 2026

* Workbench is now [**playground**](https://platform.claude.com/playground) in the Claude Console. Playground supports every Messages API parameter and includes templates that demonstrate API features such as code execution and web search. It shows the full SDK request and the API response for each run, to help you understand the API and build with it. For more, see the [Claude Help Center](https://support.claude.com/en/articles/8606378-how-do-i-use-playground) or try it at [platform.claude.com/playground](https://platform.claude.com/playground).

### August 11, 2026

* The [Compliance API](https://platform.claude.com/docs/en/manage-claude/compliance-api) now returns transcripts of Cowork and Claude Code sessions that run on your users’ machines, in beta for Claude Enterprise organizations. `GET /v1/compliance/apps/sessions/local` lists sessions across your organization, `GET /v1/compliance/apps/sessions/local/{session_id}` retrieves one session’s metadata, and `GET /v1/compliance/apps/sessions/local/{session_id}/messages` returns its transcript, all with your existing Compliance Access Key and the `read:compliance_user_data` scope. See [Sessions on users’ machines](https://platform.claude.com/docs/en/manage-claude/compliance-sessions#retrieve-local-sessions).
* We’ve added the `anthropic-workspace-id` response header to the Claude API. It carries the `wrkspc_`-prefixed ID of the workspace that the request’s API key or access token resolved to, including your organization’s default workspace. See [Identify the workspace behind an API response](https://platform.claude.com/docs/en/manage-claude/workspaces#identify-the-workspace-behind-an-api-response).

### August 10, 2026

* The introductory pricing for **Claude Sonnet 5** ($2 / $10 USD per MTok) is now the standard price: the previously scheduled increase to $3 / $15 USD per MTok on September 1, 2026, will not occur. See [Pricing](https://platform.claude.com/docs/en/about-claude/pricing).

### August 7, 2026

* You can now set a budget on a Claude Managed Agents session: a hard cap on the session’s spend, priced at public list rates. A session that reaches its budget pauses with the `budget_reached` stop reason instead of starting new model requests; changing or removing the budget resumes it. Deployments accept the same budget and apply it to each session they start. See [Session budgets](https://platform.claude.com/docs/en/managed-agents/budgets).
* You can now give a Claude Managed Agents session an advisor: a model at least as capable as the agent’s own that the session’s primary thread can consult mid-turn for strategic guidance. Configure it as a `{"type": "advisor"}` entry in the agent’s multiagent roster, naming the `model` to consult. See [Give the session an advisor](https://platform.claude.com/docs/en/managed-agents/multiagent-orchestration#give-the-session-an-advisor).
* You can now control where model inference runs for a Claude Managed Agents agent. Set `inference_geo` inside the `model` object when you create the agent (see [Pin the inference geo](https://platform.claude.com/docs/en/managed-agents/agent-setup#pin-the-inference-geo)), or [override it for a single session](https://platform.claude.com/docs/en/managed-agents/sessions#pin-the-inference-geo-for-a-session). See [Data residency](https://platform.claude.com/docs/en/manage-claude/data-residency) for the available geos and pricing.
* Claude Managed Agents sessions can now [load skills from a GitHub repository](https://platform.claude.com/docs/en/managed-agents/skills#load-skills-from-a-github-repository). When a session [mounts a repository](https://platform.claude.com/docs/en/managed-agents/github), any skills in its root `.claude/skills` directory are discovered automatically at session start and available to the agent for that session.

### August 5, 2026

* **Inference hooks** are now in beta for Claude Enterprise organizations. Point Claude at your organization’s AI security server, and each governed prompt across claude.ai, Cowork, and Claude Code is held for the server’s allow or deny verdict before inference proceeds. Requests are signed, failure handling is configurable, and every denial is recorded in the compliance [Activity Feed](https://platform.claude.com/docs/en/manage-claude/compliance-activity-feed). See [Inference hooks](https://platform.claude.com/docs/en/manage-claude/inference-hooks).
* We’ve retired the Claude Opus 4.1 model (`claude-opus-4-1-20250805`). All requests to this model on the Claude API will now return an error. We recommend upgrading to [Claude Opus 5](https://platform.claude.com/docs/en/models/opus-5/overview). Researchers can request ongoing access through the [External Researcher Access Program](https://support.claude.com/en/articles/9125743-what-is-the-external-researcher-access-program).

### August 3, 2026

* The [Compliance API](https://platform.claude.com/docs/en/manage-claude/compliance-api) now returns transcripts of Cowork sessions started on claude.ai web or mobile, in beta for Claude Enterprise organizations. `GET /v1/compliance/apps/sessions/remote` lists sessions and `GET /v1/compliance/apps/sessions/remote/{session_id}/messages` returns one session’s transcript, using your existing Compliance Access Key with the `read:compliance_user_data` scope. See [Sessions in the cloud](https://platform.claude.com/docs/en/manage-claude/compliance-sessions#retrieve-remote-sessions).

### August 1, 2026

* [Dreams](https://platform.claude.com/docs/en/managed-agents/dreams) (research preview) now supports Claude Opus 5. See [Supported models](https://platform.claude.com/docs/en/managed-agents/dreams#feature-availability).

### July 24, 2026

* We’ve launched **Claude Opus 5** (`claude-opus-5`), a step-change improvement over Claude Opus 4.8. Claude Opus 5 supports a [1M token context window](https://platform.claude.com/docs/en/build-with-claude/context-windows) (both the default and the maximum), 128k max output tokens, and [thinking](https://platform.claude.com/docs/en/build-with-claude/thinking) on by default, at $5 / $25 USD per MTok, the same pricing as Claude Opus 4.8. It’s available on the Claude API, [Claude in Amazon Bedrock](https://platform.claude.com/docs/en/build-with-claude/claude-in-amazon-bedrock), [Claude Platform on AWS](https://platform.claude.com/docs/en/build-with-claude/claude-platform-on-aws), [Claude Models on Google Cloud (Google managed)](https://platform.claude.com/docs/en/build-with-claude/claude-models-on-google-cloud/google-managed), and [Claude in Microsoft Foundry](https://platform.claude.com/docs/en/build-with-claude/claude-in-microsoft-foundry). See [Claude Opus 5](https://platform.claude.com/docs/en/models/opus-5/overview) and the [models overview](https://platform.claude.com/docs/en/models/overview) for complete specs.
* On Claude Opus 5, disabling thinking is allowed only at effort `high` or below: `thinking: {"type": "disabled"}` with effort `xhigh` or `max` returns a 400 error, a breaking change from Claude Opus 4.8. See [Effort with thinking](https://platform.claude.com/docs/en/build-with-claude/effort#effort-with-thinking).
* [Effort](https://platform.claude.com/docs/en/build-with-claude/effort) is the primary control for steering Claude Opus 5: the model supports the full ladder (`low`, `medium`, `high`, `xhigh`, `max`), with `max` for capability-critical work.
* Mid-conversation tool changes are now in beta on Claude Fable 5, Claude Mythos 5, Claude Opus 4.8, and Claude Opus 5: add or remove tools between turns of a conversation while preserving the prompt cache. Include the `mid-conversation-tool-changes-2026-07-01` beta header in your requests.
* The `fallbacks` parameter now supports a `"default"` mode, which applies Anthropic’s recommended fallback models by refusal category. Server-side fallback is in beta, and the `"default"` mode requires the `server-side-fallback-2026-07-01` beta header. See [Refusals and fallback](https://platform.claude.com/docs/en/build-with-claude/refusals-and-fallback).
* We’ve removed [fast mode](https://platform.claude.com/docs/en/build-with-claude/fast-mode) for Claude Opus 4.7. Requests to `claude-opus-4-7` with `speed: "fast"` now return an error; unlike Claude Opus 4.6, they do not fall back to standard speed. Claude Opus 4.7 itself remains available at standard speed. To continue using fast mode, migrate to [Claude Opus 5](https://platform.claude.com/docs/en/models/opus-5/overview) or Claude Opus 4.8. Read more in [Fast mode model availability](https://platform.claude.com/docs/en/build-with-claude/fast-mode#supported-models).

### July 22, 2026

* You can now set an `effort` level on a Claude Managed Agents agent’s model configuration. Pass `effort` inside the `model` object when you [create the agent](https://platform.claude.com/docs/en/managed-agents/agent-setup#create-an-agent). See [Effort levels](https://platform.claude.com/docs/en/build-with-claude/effort#effort-levels) for what each level does.
* Webhooks for Claude Managed Agents now cover the environment and memory store lifecycle: four `environment.*` event types and three `memory_store.*` event types. You can react to environment and memory store lifecycle changes without polling. See the Environment events and Memory store events tabs in [Supported event types](https://platform.claude.com/docs/en/managed-agents/webhooks#supported-event-types).
* When creating a Claude Managed Agents session, you can now [seed it with initial events](https://platform.claude.com/docs/en/managed-agents/sessions#seed-the-session-with-initial-events). Pass `initial_events` on `POST /v1/sessions` with up to 50 `user.message` and `user.define_outcome` events. A non-empty list starts the agent loop in the same call, so you don’t need a separate send-events request to start work.
* The `version` field is now optional when [updating a Claude Managed Agents agent](https://platform.claude.com/docs/en/managed-agents/agent-setup#update-an-agent). Supply it for optimistic concurrency (a mismatch returns a 409 error), or omit it to apply the update unconditionally. See [Update semantics](https://platform.claude.com/docs/en/managed-agents/agent-setup#update-semantics).
* Claude Managed Agents session thread event streams now support [event deltas](https://platform.claude.com/docs/en/managed-agents/event-deltas). `GET /v1/sessions/{session_id}/threads/{thread_id}/stream` accepts the same `event_deltas[]` query parameter as the session-level stream, so you can preview a subagent’s text as the model generates it. A connection previews only the thread it’s reading. See [Preview session thread events](https://platform.claude.com/docs/en/managed-agents/event-deltas#preview-session-thread-events).

### July 17, 2026

* The legacy **Workbench** ([platform.claude.com/workbench](https://platform.claude.com/workbench)) in the Claude Console is being sunset with access ending on August 17, 2026. Saved prompts, variables, and evals are not supported in the updated [Workbench](https://platform.claude.com/playground) in the Console. You can export any data you want to keep from the banner and under your **Organizational Settings**. For more, see [How do I use the Workbench?](https://support.claude.com/en/articles/8606378-how-do-i-use-the-workbench) in the Claude Help Center.
* The experimental prompt tools APIs for generating, improving, and templatizing prompts (`/v1/experimental/generate_prompt`, `/v1/experimental/improve_prompt`, and `/v1/experimental/templatize_prompt`) are being retired along with the Workbench on August 17, 2026. After removal, requests to these endpoints will return an error.

### July 15, 2026

* [Mid-conversation system messages](https://platform.claude.com/docs/en/build-with-claude/mid-conversation-system-messages) are available on Claude Fable 5, Claude Mythos 5, and Claude Opus 4.8, on the Claude API, [Claude in Amazon Bedrock](https://platform.claude.com/docs/en/build-with-claude/claude-in-amazon-bedrock), and [Claude Models on Google Cloud (Google managed)](https://platform.claude.com/docs/en/build-with-claude/claude-models-on-google-cloud/google-managed). No beta header is required. This corrects earlier availability notes.

### July 14, 2026

* You can now manage the people in your **Claude Enterprise** (claude.ai) organization with the Admin API (see the [Admin API reference](https://platform.claude.com/docs/en/api/beta/organization)), in beta for all Claude Enterprise organizations: list members and look them up by email address, change a member’s role, remove members, send and withdraw invites, manage groups and their membership, and read custom roles. Group and custom-role requests require the `anthropic-beta: ce-user-management-2026-07-13` beta header; member and invite requests take no beta header. An Admin API key with the `read:org_audit` scope can also call every user-management `GET` endpoint. See [User management](https://platform.claude.com/docs/en/manage-claude/user-management).

### July 10, 2026

* [Dreams](https://platform.claude.com/docs/en/managed-agents/dreams) (research preview) now supports Claude Fable 5 and Claude Sonnet 5. See [Supported models](https://platform.claude.com/docs/en/managed-agents/dreams#feature-availability).
* We’ve expanded the [Access Transparency](https://platform.claude.com/docs/en/manage-claude/access-transparency) documentation of `cmek_preserve` events with a filter example, an example event payload, and two preservation reason codes (`policy_violation_investigation`, `csae_report`). The documentation now also clarifies that a preservation event is written whether the preservation was initiated by a human reviewer or an automated safety pipeline. See [CMEK content preservation](https://platform.claude.com/docs/en/manage-claude/access-transparency#cmek-content-preservation).

### July 8, 2026

* You can now set an expiration when you create an API key or an Admin API key. You create them on the Claude Console’s [API keys](https://platform.claude.com/settings/keys) and [Admin keys](https://platform.claude.com/settings/admin-keys) pages. Choose a preset, a custom duration, or **Never**. For keys with a lifetime of at least 7 days, Anthropic emails the creator before expiration. Existing keys are unaffected. The Admin API reports each key’s expiration in the `expires_at` field of [List API Keys](https://platform.claude.com/docs/en/api/beta/organization/api_keys/list). See [Key expiration](https://platform.claude.com/docs/en/manage-claude/api-keys#key-expiration) in the Developer API keys guide.

### July 2, 2026

* We’ve added the `agent-memory-2026-07-22` beta header, which changes how [listing memories](https://platform.claude.com/docs/en/managed-agents/memory#list-memories) (`GET /v1/memory_stores/{memory_store_id}/memories`) behaves: results are returned in a stable, server-defined order and the `order_by` and `order` parameters are ignored; `depth` accepts only `0`, `1`, or being omitted (other values return a `400` error); and `path_prefix` must end with `/` and matches whole path segments instead of a substring. Page cursors issued without the header aren’t valid with it, so restart from the first page when you adopt it. On memory store endpoints, `agent-memory-2026-07-22` replaces `managed-agents-2026-04-01`; sending both returns a `400` error. On July 22, 2026, the `managed-agents-2026-04-01` header adopts the same list behavior. See [Beta headers](https://platform.claude.com/docs/en/api/beta-headers#endpoint-specific-headers).
* The Python (0.116.0), TypeScript (0.110.0), Go (1.56.0), Java (2.48.0), Ruby (1.55.0), PHP (0.36.0), C# (12.35.0), and CLI (1.16.0) SDKs now send `agent-memory-2026-07-22` on all memory store calls instead of `managed-agents-2026-04-01`. If your code passes `betas` explicitly on memory store calls, replace `managed-agents-2026-04-01` with `agent-memory-2026-07-22` there rather than adding a second value.

### July 1, 2026

* We’ve restored access to Claude Fable 5 and Claude Mythos 5. See [our statement](https://www.anthropic.com/news/redeploying-fable-5) for more information.

### June 30, 2026

* We’ve launched **Claude Sonnet 5** (`claude-sonnet-5`), the next generation of our Sonnet model family, at introductory pricing of $2 / $10 USD per MTok (made the standard price on August 10, 2026). Claude Sonnet 5 supports a [1M token context window](https://platform.claude.com/docs/en/build-with-claude/context-windows), 128k max output tokens, and the same set of tools and platform features as Claude Sonnet 4.6, except [Priority Tier](https://platform.claude.com/docs/en/api/service-tiers#supported-models), which is not available on Claude Sonnet 5. Three behavior changes apply when migrating: [adaptive thinking](https://platform.claude.com/docs/en/build-with-claude/thinking) is now on by default; manual extended thinking (`thinking: {type: "enabled", budget_tokens: N}`) is removed and returns a 400 error (it was deprecated on Sonnet 4.6); and setting sampling parameters (`temperature`, `top_p`, `top_k`) to non-default values returns a 400 error. Claude Sonnet 5 also uses a new tokenizer that produces approximately 30% more tokens for the same text. The exact increase depends on the content and workload shape. See [Claude Sonnet 5](https://platform.claude.com/docs/en/models/sonnet-5/overview) for details. For behavioral differences and model-specific prompting patterns, see [Prompting Claude Sonnet 5](https://platform.claude.com/docs/en/build-with-claude/prompt-engineering/prompting-claude-sonnet-5).
* Claude Managed Agents session event streams now support [event deltas](https://platform.claude.com/docs/en/managed-agents/event-deltas). Opt in with the `event_deltas[]` query parameter on `GET /v1/sessions/{session_id}/events/stream`. The `event_start` and `event_delta` events preview an agent message’s text as it’s generated, before the complete `agent.message` event arrives.
* [Listing sessions](https://platform.claude.com/docs/en/managed-agents/session-operations#listing-sessions) for Claude Managed Agents now supports backward pagination. `GET /v1/sessions` returns a `prev_page` cursor alongside `next_page`; pass it as the `page` parameter to return to the previous page. See [Pagination](https://platform.claude.com/docs/en/api/overview#pagination).
* When creating a Claude Managed Agents session, you can now [override the agent’s configuration for that session](https://platform.claude.com/docs/en/managed-agents/sessions#override-agent-configuration-for-a-session). Pass `agent` with `type: "agent_with_overrides"` to replace the model, system prompt, tools, MCP servers, or skills for a single session. The agent itself is unchanged.
* Claude Managed Agents vaults now support an `injection_location` setting on [environment variable credentials](https://platform.claude.com/docs/en/managed-agents/vaults#add-a-credential) (the Environment variable tab). It controls whether the credential’s value is substituted, at egress, into the agent’s outbound request headers, the request body, or both.
* Webhooks for Claude Managed Agents now cover the agent, deployment, and deployment run lifecycle. You can react to a newly published agent version, a paused deployment, or a failed scheduled run without polling. See the Agent events, Deployment events, and Deployment run events tabs in [Supported event types](https://platform.claude.com/docs/en/managed-agents/webhooks#supported-event-types).

### June 29, 2026

* We’ve removed [fast mode](https://platform.claude.com/docs/en/build-with-claude/fast-mode) for Claude Opus 4.6. Requests to `claude-opus-4-6` with `speed: "fast"` no longer run at fast speed or premium pricing: they run at standard speed, are billed at standard rates, and do not return an error. The response’s `usage.speed` field reports the speed used. To continue using fast mode, migrate to [Claude Opus 4.8](https://platform.claude.com/docs/en/models/opus-4-8/overview). Read more in [Fast mode model availability](https://platform.claude.com/docs/en/build-with-claude/fast-mode#supported-models).

### June 26, 2026

* We’ve raised [rate limits](https://platform.claude.com/docs/en/api/rate-limits) across the Claude API. Claude Sonnet and Claude Haiku rate limits now match Claude Opus at every usage tier, and usage tiers have been consolidated into three: Start, Build, and Scale. Most organizations move to a higher tier, no organization receives lower limits than before, and no action is required. You can [view your tier and current limits](https://platform.claude.com/settings/limits) in the Claude Console.

### June 25, 2026

* We’ve deprecated [fast mode](https://platform.claude.com/docs/en/build-with-claude/fast-mode) for Claude Opus 4.7, with removal on July 24, 2026. After removal, requests to `claude-opus-4-7` with `speed: "fast"` will return an error. Migrate to fast mode for Claude Opus 4.8. Read more in [Fast mode model availability](https://platform.claude.com/docs/en/build-with-claude/fast-mode#supported-models).

### June 22, 2026

* **MCP tunnels** (research preview): the management API moved from `/v1/organizations/tunnels` on the Admin API to `/v1/tunnels` on the Claude API. The new surface uses the `anthropic-beta: mcp-tunnels-2026-06-22` header and the `workspace:manage_tunnels` WIF scope. The previous surface remains available during a migration window. See the [Tunnels API reference](https://platform.claude.com/docs/en/api/beta/tunnels).

### June 18, 2026

* The Python, TypeScript, Go, Java, Ruby, PHP, and C# SDKs now include support for `code_execution_20260120`, the [code execution tool](https://platform.claude.com/docs/en/agents-and-tools/tool-use/code-execution-tool) version that adds REPL state persistence and is the minimum version for [programmatic tool calling](https://platform.claude.com/docs/en/agents-and-tools/tool-use/programmatic-tool-calling). To adopt it, set the tool’s `type` to `code_execution_20260120`; no beta header is required. It’s available on Claude Fable 5, Claude Mythos 5, Claude Opus 4.5 and newer, and Claude Sonnet 4.5 and newer; see the code execution tool’s [API support](https://platform.claude.com/docs/en/agents-and-tools/tool-use/code-execution-tool#availability-feature-support) section.

### June 15, 2026

* We’ve retired the Claude Sonnet 4 model (`claude-sonnet-4-20250514`) and the Claude Opus 4 model (`claude-opus-4-20250514`). All requests to these models on the Claude API will now return an error. We recommend upgrading to [Claude Sonnet 4.6](https://platform.claude.com/docs/en/models/overview#latest-models-comparison) and [Claude Opus 4.8](https://platform.claude.com/docs/en/models/opus-4-8/overview) respectively. Researchers can request ongoing access through the [External Researcher Access Program](https://support.claude.com/en/articles/9125743-what-is-the-external-researcher-access-program).

### June 11, 2026

* The [code execution tool](https://platform.claude.com/docs/en/agents-and-tools/tool-use/code-execution-tool) now supports `code_execution_20260521`, which discloses the 90-second per-cell execution time limit in the tool description so Claude can budget long-running cells. No beta header is required.
* The [web search tool](https://platform.claude.com/docs/en/agents-and-tools/tool-use/web-search-tool) and [web fetch tool](https://platform.claude.com/docs/en/agents-and-tools/tool-use/web-fetch-tool) now support `web_search_20260318` and `web_fetch_20260318`, adding a `response_inclusion` parameter to drop consumed result blocks from the API response for agentic workflows. No beta header is required.

### June 10, 2026

* The `GET /v1/environments/{id}/work` endpoint, which lists pending work for a [self-hosted sandbox](https://platform.claude.com/docs/en/managed-agents/self-hosted-sandboxes), is now available on [Claude Platform on AWS](https://platform.claude.com/docs/en/build-with-claude/claude-platform-on-aws). See [IAM actions for Claude Platform on AWS](https://platform.claude.com/docs/en/api/claude-platform-on-aws-iam-actions) for the `GetEnvironment` action that authorizes it.

### June 9, 2026

* We’ve launched **Claude Fable 5** (`claude-fable-5`), our most capable model open to all customers, alongside **Claude Mythos 5** (`claude-mythos-5`) for Project Glasswing participants. Both models support a [1M token context window](https://platform.claude.com/docs/en/build-with-claude/context-windows) by default, 128k max output tokens, and always-on [adaptive thinking](https://platform.claude.com/docs/en/build-with-claude/thinking). See [Claude Fable 5](https://platform.claude.com/docs/en/models/fable-5/overview) for specifications, pricing, and availability.
* Claude Fable 5 and Claude Mythos 5 use the tokenizer introduced with Claude Opus 4.7. Compared to models before Claude Opus 4.7, the same text produces roughly 30% more tokens. The exact increase depends on the content and workload shape. Use the token counting API with `model: "claude-fable-5"` to measure your prompts under the new tokenizer. See [Token counts on Claude Fable and Claude Mythos models](https://platform.claude.com/docs/en/build-with-claude/token-counting#token-counts-on-claude-fable-5).
* Claude Fable 5 runs safety classifiers on requests and during response generation. When a classifier declines a request, the Messages API returns `stop_reason: "refusal"`. You are not billed for a request refused before any output is generated. An opt-in `fallbacks` parameter (in beta on the Claude API and Claude Platform on AWS; not supported on the Message Batches API) re-runs refused requests on another model, billed at the fallback model’s rates. See [Handling stop reasons](https://platform.claude.com/docs/en/build-with-claude/handling-stop-reasons).
* The [`stop_details.category`](https://platform.claude.com/docs/en/build-with-claude/refusals-and-fallback/reference/categories) field on refusal responses now includes `"reasoning_extraction"` on Claude Fable 5, returned when a request is blocked under Anthropic’s Terms of Service restrictions on reverse engineering or duplicating model outputs. The existing `"cyber"` and `"bio"` categories are unchanged. No beta header is required.
* On Claude Fable 5 and Claude Mythos 5, [adaptive thinking](https://platform.claude.com/docs/en/build-with-claude/thinking) is the only thinking mode: `thinking: {"type": "disabled"}` is not supported, and manual extended thinking budgets and assistant prefill are not supported (both return a 400 error).
* On Claude Fable 5 and Claude Mythos 5, `thinking.display` defaults to `"omitted"`, the same as Claude Opus 4.8, Claude Opus 4.7, and Claude Mythos Preview; set `display: "summarized"` to receive readable thinking summaries. The raw chain of thought is never returned; pass thinking blocks back unchanged in multi-turn conversations on the same model. See [Display defaults by model](https://platform.claude.com/docs/en/build-with-claude/thinking/reference/configuration#display-defaults-by-model).
* Claude Fable 5 requires 30-day data retention and is not available under zero data retention. See [Model-specific data retention requirements](https://platform.claude.com/docs/en/manage-claude/api-and-data-retention#model-specific-data-retention-requirements).
* Claude Managed Agents now supports [scheduled deployments](https://platform.claude.com/docs/en/managed-agents/scheduled-deployments), letting you run sessions on a cron schedule without managing your own scheduler.
* Claude Managed Agents vaults now support [environment variable credentials](https://platform.claude.com/docs/en/managed-agents/vaults#add-a-credential), so you can securely inject secrets into the agent’s sandbox for CLIs, SDKs, and other services that authenticate through environment variables.
* The [Compliance API](https://platform.claude.com/docs/en/manage-claude/compliance-api) [Activity Feed](https://platform.claude.com/docs/en/manage-claude/compliance-activity-feed) (`GET /v1/compliance/activities`) is now available on [Claude Platform on AWS](https://platform.claude.com/docs/en/build-with-claude/claude-platform-on-aws). See [Compliance IAM actions for Claude Platform on AWS](https://platform.claude.com/docs/en/api/claude-platform-on-aws-iam-actions#compliance) for the `ListComplianceActivities` action that authorizes it.
* The `session.thread_*` webhook events now include a `session_thread_id` field identifying the multiagent thread that triggered the event.
* We’ve released a [Swift package](https://platform.claude.com/docs/en/cli-sdks-libraries/libraries/apple-foundation-models) in beta that adds Claude as a server-side `LanguageModel` in Apple’s Foundation Models framework. Call Claude through the same `LanguageModelSession` API as Apple’s on-device model on iOS 27, macOS 27, visionOS 27, and watchOS 27 (beta).

### June 5, 2026

* We announced the deprecation of the Claude Opus 4.1 model (`claude-opus-4-1-20250805`), with retirement on the Claude API scheduled for August 5, 2026. We recommend migrating to [Claude Opus 4.8](https://platform.claude.com/docs/en/models/opus-4-8/overview). Read more in [Model deprecations](https://platform.claude.com/docs/en/about-claude/model-deprecations).

### June 2, 2026

* The [advisor tool](https://platform.claude.com/docs/en/agents-and-tools/tool-use/advisor-tool) now supports a `max_tokens` parameter to cap the advisor model’s output for each call, reducing latency and output token cost for workloads that don’t need full-length advisor responses. Set `tools[].max_tokens` on the advisor tool definition; see [Capping advisor output](https://platform.claude.com/docs/en/agents-and-tools/tool-use/advisor-tool#capping-advisor-output).
* On the Claude API, you are no longer billed for a request when it returns `stop_reason: "refusal"` without Claude having generated any output. See [Streaming refusals](https://platform.claude.com/docs/en/test-and-evaluate/strengthen-guardrails/handle-streaming-refusals) for detecting and handling refusals.

### May 29, 2026

* Claude Managed Agents [webhooks](https://platform.claude.com/docs/en/managed-agents/webhooks), [multiagent orchestration](https://platform.claude.com/docs/en/managed-agents/multiagent-orchestration), and [self-hosted sandboxes](https://platform.claude.com/docs/en/managed-agents/self-hosted-sandboxes) are now available on [Claude Platform on AWS](https://platform.claude.com/docs/en/build-with-claude/claude-platform-on-aws). See [IAM actions for Claude Platform on AWS](https://platform.claude.com/docs/en/api/claude-platform-on-aws-iam-actions) for the new IAM actions and the `AnthropicSelfHostedEnvironmentAccess` managed policy.

### May 28, 2026

* We’ve launched **Claude Opus 4.8** (claude-opus-4-8), our most capable model. Claude Opus 4.8 supports a [1M token context window](https://platform.claude.com/docs/en/build-with-claude/context-windows) by default on the Claude API, Amazon Bedrock, Google Cloud, and Microsoft Foundry, 128k max output tokens, and the same set of tools and platform features as Claude Opus 4.7. See the [migration guide](https://platform.claude.com/docs/en/about-claude/models/migration-guide) for baseline settings, features, and migration guidance.
* We’ve launched [mid-conversation system messages](https://platform.claude.com/docs/en/build-with-claude/mid-conversation-system-messages). On Claude Opus 4.8, you can send `role: "system"` messages after a user turn (subject to [placement rules](https://platform.claude.com/docs/en/build-with-claude/mid-conversation-system-messages#limitations)) in the `messages` array, preserving prompt cache hits when instructions change during a long-running session. No beta header is required.
* The [`stop_details`](https://platform.claude.com/docs/en/build-with-claude/refusals-and-fallback#refusal-response) field on refusal responses is now publicly documented; it returns a `category` (`cyber`, `bio`, or `null`) and a human-readable `explanation`, so your application can route different classes of refusal to the right next step. No beta header is required.
* On Claude Opus 4.8, the [effort parameter](https://platform.claude.com/docs/en/build-with-claude/effort) defaults to `high` across all surfaces, including Claude Code and the Messages API.
* On Claude Opus 4.8, the minimum cacheable prompt length for [prompt caching](https://platform.claude.com/docs/en/build-with-claude/prompt-caching) is 1,024 tokens, lower than on Claude Opus 4.7.
* With [adaptive thinking](https://platform.claude.com/docs/en/build-with-claude/thinking) enabled, Claude Opus 4.8 triggers reasoning only when a turn needs it, reducing wasted thinking tokens compared to Claude Opus 4.7 at the same effort level.
* Claude Opus 4.8 supports [high-resolution image input](https://platform.claude.com/docs/en/build-with-claude/vision#high-resolution-image-support-on-claude-opus-4-7) (up to 2,576 pixels on the long edge), same as Claude Opus 4.7.
* [Task budgets](https://platform.claude.com/docs/en/build-with-claude/task-budgets) now support Claude Opus 4.8.
* The [advisor tool](https://platform.claude.com/docs/en/agents-and-tools/tool-use/advisor-tool) now supports Claude Opus 4.8.
* [Computer use](https://platform.claude.com/docs/en/agents-and-tools/tool-use/computer-use-tool) now supports Claude Opus 4.8.
* [Fast mode](https://platform.claude.com/docs/en/build-with-claude/fast-mode) for Claude Opus 4.8 is available as a research preview on the Claude API only.
* Setting the sampling parameters `temperature`, `top_p`, or `top_k` to a non-default value returns a 400 error on Claude Opus 4.8, same as on Claude Opus 4.7. See the [migration guide](https://platform.claude.com/docs/en/about-claude/models/migration-guide) for details.
* In Claude Code, we’ve expanded Auto mode to more users for long-running tasks. See the [Claude Code documentation](https://code.claude.com/docs).
* In Claude Code, Max plan users now default to [fast mode](https://platform.claude.com/docs/en/build-with-claude/fast-mode) on Claude Opus 4.8. See the [Claude Code documentation](https://code.claude.com/docs).
* In Claude Code, Workflows are available as a research preview, letting you define and run multistep agentic plans. See the [Claude Code documentation](https://code.claude.com/docs).
* We’ve deprecated [fast mode](https://platform.claude.com/docs/en/build-with-claude/fast-mode) for Claude Opus 4.6, with removal approximately 30 days after launch. Migrate to fast mode for Claude Opus 4.8 or Claude Opus 4.7. Read more in [Fast mode model availability](https://platform.claude.com/docs/en/build-with-claude/fast-mode#supported-models).
* For updates to claude.ai, Cowork, Claude for Microsoft 365, and other Claude apps in this release, see the [release notes for Claude Apps](https://support.claude.com/en/articles/12138966-release-notes).

### May 27, 2026

* The Messages API response now includes [`usage.output_tokens_details.thinking_tokens`](https://platform.claude.com/docs/en/build-with-claude/thinking/pricing#how-usage-is-counted), reporting how many of the billed output tokens were extended thinking. When streaming, the breakdown appears only on the final `message_delta` event. No beta header is required.

### May 19, 2026

* [MCP tunnels](https://platform.claude.com/docs/en/agents-and-tools/mcp-tunnels/overview) is now available as a research preview, so you can connect to MCP servers in your private network.
* Self-hosted sandboxes are now available for Claude Managed Agents, as an alternative to running tool execution in Anthropic’s infrastructure. See [Self-hosted sandboxes](https://platform.claude.com/docs/en/managed-agents/self-hosted-sandboxes).
* With Claude Managed Agents, you can now update the agent’s MCP server and tool configurations associated with an active session.
* With Claude Managed Agents, large outputs from `agent_toolset` and MCP tools exceeding 100k characters (about 25k tokens) are now automatically spilled to a file in the sandbox. The model receives a truncated preview with the file path and can read the full content from there.

### May 18, 2026

* The [web search tool](https://platform.claude.com/docs/en/agents-and-tools/tool-use/web-search-tool) now returns richer SEC filing data, making it easier to ground financial research agents, earnings analysis, and due-diligence workflows in primary sources with citations.

### May 13, 2026

* We’ve launched [cache diagnostics](https://platform.claude.com/docs/en/build-with-claude/cache-diagnostics) in beta. Pass `diagnostics.previous_message_id` on a Messages request and the API reports a `cache_miss_reason` explaining where the prompt cache prefix diverged from the previous turn. Include the `cache-diagnosis-2026-04-07` beta header in your requests.

### May 12, 2026

* [Fast mode](https://platform.claude.com/docs/en/build-with-claude/fast-mode) (research preview) now supports Claude Opus 4.7. Set `speed: "fast"` with `model: "claude-opus-4-7"` and the `fast-mode-2026-02-01` beta header for significantly faster output token generation at premium pricing. Pricing, rate limits, and waitlist access are the same as for Claude Opus 4.6 fast mode.

### May 11, 2026

* We’ve launched **Claude Platform on AWS**, bringing the Claude API to Anthropic-managed infrastructure accessible through AWS, with AWS billing and IAM authentication. Access the full Messages API, Files API, Message Batches API, Claude Managed Agents, Agent Skills, code execution, and tool use through native AWS endpoints. Learn more in [Claude Platform on AWS](https://platform.claude.com/docs/en/build-with-claude/claude-platform-on-aws).

### May 6, 2026

* [Multiagent orchestration](https://platform.claude.com/docs/en/managed-agents/multiagent-orchestration) and [Outcomes](https://platform.claude.com/docs/en/managed-agents/define-outcomes) are now in beta under the standard `managed-agents-2026-04-01` beta header.
* Claude Managed Agents vault credential background refresh is now supported for `mcp_oauth` credentials. See [Authenticate with vaults](https://platform.claude.com/docs/en/managed-agents/vaults).
* Webhooks for Claude Managed Agents are now supported. Webhook event types include session and vault lifecycle events. See [Subscribe to webhooks](https://platform.claude.com/docs/en/managed-agents/webhooks).
* Additional filtering and sorting options are now supported for Claude Managed Agents. Sessions can be filtered by status, and events can be filtered by type. Events can now be filtered by creation time.
* [Dreams](https://platform.claude.com/docs/en/managed-agents/dreams) for Claude Managed Agents are now available as a research preview. A dream reads an existing memory store alongside past session transcripts and produces a reorganized output memory store with duplicates merged, stale entries replaced, and new insights surfaced. Dream endpoints are gated by the `dreaming-2026-04-21` beta header. [Request access](https://claude.com/form/claude-managed-agents) to try it.

### May 4, 2026

* We’ve launched [Workload Identity Federation](https://platform.claude.com/docs/en/manage-claude/workload-identity-federation). Authenticate workloads to the Claude API with short-lived OIDC tokens from your own identity provider (AWS IAM, Google Cloud, GitHub Actions, Kubernetes, Microsoft Entra ID, Okta, SPIFFE, and more) instead of long-lived static API keys. Configure issuers and federation rules in the Claude Console, and the SDK handles token exchange and refresh automatically. See [Authentication](https://platform.claude.com/docs/en/manage-claude/authentication).

### April 30, 2026

* We’ve retired the 1M token context window beta (`context-1m-2025-08-07`) for Claude Sonnet 4.5 and Claude Sonnet 4. The beta header now has no effect on these models, and requests exceeding the standard 200k-token context window return an error. To use the 1M context window, migrate to [Claude Sonnet 4.6](https://platform.claude.com/docs/en/models/overview#latest-models-comparison) or [Claude Opus 4.6](https://platform.claude.com/docs/en/models/overview#latest-models-comparison), where it’s included at standard pricing with no beta header required.

### April 29, 2026

* We’ve released the [Claude API skill](https://platform.claude.com/docs/en/agents-and-tools/agent-skills/claude-api-skill), an open-source [Agent Skill](https://platform.claude.com/docs/en/agents-and-tools/agent-skills/overview) that gives Claude up-to-date reference material for building on the Messages API and Claude Managed Agents across eight languages. The skill is bundled with Claude Code and available in the [Anthropic skills repository](https://github.com/anthropics/skills/tree/main/skills/claude-api).

### April 24, 2026

* We’ve released the [Rate Limits API](https://platform.claude.com/docs/en/manage-claude/rate-limits-api), allowing administrators to programmatically query the rate limits configured for their organization and workspaces.

### April 23, 2026

* Memory for Claude Managed Agents is now available in beta under the standard `managed-agents-2026-04-01` header. See [Using agent memory](https://platform.claude.com/docs/en/managed-agents/memory) for the full integration guide.

### April 20, 2026

* We’ve retired the Claude Haiku 3 model (`claude-3-haiku-20240307`). All requests to this model will now return an error. We recommend upgrading to [Claude Haiku 4.5](https://platform.claude.com/docs/en/models/overview#latest-models-comparison).

### April 16, 2026

* We’ve [launched Claude Opus 4.7](https://www.anthropic.com/news/claude-opus-4-7), our most capable model for complex reasoning and agentic coding, at the same $5 / $25 USD per MTok pricing as Claude Opus 4.6. See [Claude Opus 4.7](https://platform.claude.com/docs/en/models/opus-4-7/overview) for its specifications. Opus 4.7 includes an updated tokenizer and API breaking changes versus Opus 4.6; see [Migration guides](https://platform.claude.com/docs/en/about-claude/models/migration-guide) before upgrading.
* [Claude in Amazon Bedrock](https://platform.claude.com/docs/en/build-with-claude/claude-in-amazon-bedrock) is now open to all Amazon Bedrock customers. Claude Opus 4.7 and Claude Haiku 4.5 are available self-serve from the Bedrock console through the Messages API endpoint at `/anthropic/v1/messages`, in 27 AWS regions with global and regional endpoints.
* We’ve launched [task budgets](https://platform.claude.com/docs/en/build-with-claude/task-budgets) in beta on Claude Opus 4.7. Give Claude an advisory token budget for a full agentic loop (thinking, tool calls, tool results, and output) and the model sees a running countdown, using it to prioritize work and finish gracefully as the budget is consumed. Include the `task-budgets-2026-03-13` beta header in your requests.
* Claude Opus 4.7 supports [high-resolution image input](https://platform.claude.com/docs/en/build-with-claude/vision#high-resolution-image-support-on-claude-opus-4-7), raising the maximum image resolution from 1,568 to 2,576 pixels on the long edge for improved performance on computer use, screenshot understanding, and document analysis. High-resolution support is automatic and requires no beta header; images might use up to approximately 3x more image tokens than on prior models.
* We’ve added the `xhigh` [effort](https://platform.claude.com/docs/en/build-with-claude/effort) level on Claude Opus 4.7. `xhigh` sits between `high` and `max` and is tuned for long-running agentic and coding tasks (over 30 minutes) with token budgets in the millions. No beta header is required.

### April 14, 2026

* We announced the deprecation of the Claude Sonnet 4 model (`claude-sonnet-4-20250514`) and the Claude Opus 4 model (`claude-opus-4-20250514`), with retirement on the Claude API scheduled for June 15, 2026. We recommend migrating to [Claude Sonnet 4.6](https://platform.claude.com/docs/en/models/overview#latest-models-comparison) and [Claude Opus 4.8](https://platform.claude.com/docs/en/models/opus-4-8/overview) respectively. Read more in [Model deprecations](https://platform.claude.com/docs/en/about-claude/model-deprecations).

### April 9, 2026

* We’ve launched the [advisor tool](https://platform.claude.com/docs/en/agents-and-tools/tool-use/advisor-tool) in beta. Pair a faster executor model with a higher-intelligence advisor model that provides strategic guidance mid-generation, so long-horizon agentic workloads get close to advisor-solo quality while the bulk of token generation happens at executor-model rates. Include the beta header `advisor-tool-2026-03-01` in your requests.

### April 8, 2026

* We’ve launched **Claude Managed Agents** in beta, a fully managed agent harness for running Claude as an autonomous agent with secure sandboxing, built-in tools, and server-sent event streaming. Create agents, configure containers, and run sessions through the API. All endpoints require the `managed-agents-2026-04-01` beta header. Learn more in [Claude Managed Agents overview](https://platform.claude.com/docs/en/managed-agents/overview).
* We’ve launched the **`ant` CLI**, a command-line client for the Claude API that enables faster interaction with the Claude API, native integration with Claude Code, and versioning of API resources in YAML files. Learn more in the [CLI quickstart](https://platform.claude.com/docs/en/cli-sdks-libraries/cli/quickstart).

### April 7, 2026

* We announced [Claude Mythos Preview](https://anthropic.com/glasswing) is available as a gated research preview for defensive cybersecurity work as part of [Project Glasswing](https://anthropic.com/glasswing). Access is invitation-only.
* The [Messages API](https://platform.claude.com/docs/en/api/messages) is now available on Amazon Bedrock in research preview. The new Claude in Amazon Bedrock endpoint at `/anthropic/v1/messages` uses the same request shape as the first-party Claude API and runs on AWS-managed infrastructure with zero operator access. It’s available in `us-east-1`. Contact your Anthropic account executive to request access. Learn more in [Claude in Amazon Bedrock (`bedrock-mantle`)](https://platform.claude.com/docs/en/build-with-claude/claude-in-amazon-bedrock).

### March 30, 2026

* We’ve raised the `max_tokens` cap to [300k on the Message Batches API](https://platform.claude.com/docs/en/build-with-claude/batch-processing#extended-output-beta) for Claude Opus 4.6 and Sonnet 4.6. Include the `output-300k-2026-03-24` beta header to generate longer single-turn outputs for long-form content, structured data, and large code generation tasks.
* We’re retiring the 1M token context window beta for Claude Sonnet 4.5 and Claude Sonnet 4 on **April 30, 2026**. After that date, the `context-1m-2025-08-07` beta header will have no effect on these models, and requests that exceed the standard 200k-token context window will return an error. To continue using 1M context windows, migrate to [Claude Sonnet 4.6](https://platform.claude.com/docs/en/models/overview#latest-models-comparison) or [Claude Opus 4.6](https://platform.claude.com/docs/en/models/overview#latest-models-comparison), which support the full 1M token context window at standard pricing with no beta header required.

### March 18, 2026

* We’ve added model capability fields to the [Models API](https://platform.claude.com/docs/en/api/models/list). `GET /v1/models` and `GET /v1/models/{model_id}` now return `max_input_tokens`, `max_tokens`, and a `capabilities` object. Query the API to discover what each model supports.

### March 16, 2026

* We’ve launched the `display` field for extended thinking, letting you omit thinking content from responses for faster streaming. Set `thinking.display: "omitted"` to receive thinking blocks with an empty `thinking` field and the `signature` preserved for multi-turn continuity. Billing is unchanged. Learn more in [Display values](https://platform.claude.com/docs/en/build-with-claude/thinking/reference/configuration#display-values).

### March 13, 2026

* The [1M token context window](https://platform.claude.com/docs/en/build-with-claude/context-windows) is out of beta for Claude Opus 4.6 and Sonnet 4.6, at standard pricing. Requests over 200k tokens work automatically for these models with no beta header required. The 1M token context window remains in beta for Claude Sonnet 4.5 and Sonnet 4.
* We’ve removed the dedicated 1M rate limits for all supported models. Your standard account limits now apply across every context length.
* We’ve raised the media limit from 100 to 600 images or PDF pages for each request when using the 1M token context window.

### February 19, 2026

* We’ve launched **automatic caching** for the Messages API. Add a single `cache_control` field to your request body and the system automatically caches the last cacheable block, moving the cache point forward as conversations grow. No manual breakpoint management required. Works alongside existing block-level cache control for fine-grained optimization. Available on the Claude API and Microsoft Foundry. Learn more in [Automatic caching](https://platform.claude.com/docs/en/build-with-claude/prompt-caching#automatic-caching).
* We’ve retired the Claude Sonnet 3.7 model (`claude-3-7-sonnet-20250219`) and the Claude Haiku 3.5 model (`claude-3-5-haiku-20241022`). All requests to Claude Sonnet 3.7 will now return an error. Requests to Claude Haiku 3.5 on the Claude API will now return an error; it remains available on Amazon Bedrock and Google Cloud. We recommend upgrading to [Claude Sonnet 4.6](https://platform.claude.com/docs/en/models/overview#latest-models-comparison) and [Claude Haiku 4.5](https://platform.claude.com/docs/en/models/overview#latest-models-comparison) respectively. Researchers can request ongoing access through the [External Researcher Access Program](https://support.claude.com/en/articles/9125743-what-is-the-external-researcher-access-program).
* We announced the deprecation of the Claude Haiku 3 model (`claude-3-haiku-20240307`), with retirement scheduled for April 20, 2026. We recommend migrating to [Claude Haiku 4.5](https://platform.claude.com/docs/en/models/overview#latest-models-comparison). Read more in [Model deprecations](https://platform.claude.com/docs/en/about-claude/model-deprecations).

### February 17, 2026

* We’ve [launched Claude Sonnet 4.6](https://www.anthropic.com/news/claude-sonnet-4-6), our latest balanced model combining speed and intelligence for everyday tasks. Sonnet 4.6 delivers improved agentic search performance while consuming fewer tokens. Sonnet 4.6 supports [extended thinking](https://platform.claude.com/docs/en/build-with-claude/extended-thinking) and a [1M token context window](https://platform.claude.com/docs/en/build-with-claude/context-windows), which is in beta. See [Models overview](https://platform.claude.com/docs/en/models/overview) for details.
* API [code execution](https://platform.claude.com/docs/en/agents-and-tools/tool-use/code-execution-tool) is now **free when used with web search or web fetch**. Sandboxed code execution improves model capability and token efficiency. See the [pricing details](https://platform.claude.com/docs/en/agents-and-tools/tool-use/code-execution-tool#usage-and-pricing) for standalone usage.
* The [web search tool](https://platform.claude.com/docs/en/agents-and-tools/tool-use/web-search-tool) and [programmatic tool calling](https://platform.claude.com/docs/en/agents-and-tools/tool-use/programmatic-tool-calling) are available with no beta header required. Web search and web fetch now support [dynamic filtering](https://platform.claude.com/docs/en/agents-and-tools/tool-use/web-search-tool#dynamic-filtering), which uses code execution to filter results before they reach the context window for better performance and reduced token cost.
* The [code execution tool](https://platform.claude.com/docs/en/agents-and-tools/tool-use/code-execution-tool), [web fetch tool](https://platform.claude.com/docs/en/agents-and-tools/tool-use/web-fetch-tool), [tool search tool](https://platform.claude.com/docs/en/agents-and-tools/tool-use/tool-search-tool), [tool use examples](https://platform.claude.com/docs/en/agents-and-tools/tool-use/define-tools#providing-tool-use-examples), and [memory tool](https://platform.claude.com/docs/en/agents-and-tools/tool-use/memory-tool) no longer require a beta header.

### February 7, 2026

* We’ve launched [fast mode](https://platform.claude.com/docs/en/build-with-claude/fast-mode) in research preview for Claude Opus 4.6, providing significantly faster output token generation through the `speed` parameter. Fast mode is up to 2.5x as fast at premium pricing. Access at launch is through a waitlist.

### February 5, 2026

* We’ve [launched Claude Opus 4.6](https://www.anthropic.com/news/claude-opus-4-6), our most intelligent model for complex agentic tasks and long-horizon work. For Opus 4.6, we recommend [adaptive thinking](https://platform.claude.com/docs/en/build-with-claude/thinking) (`thinking: {type: "adaptive"}`); manual thinking (`type: "enabled"` with `budget_tokens`) is deprecated. Opus 4.6 does not support prefilling assistant messages. Learn more in [Claude Opus 4.6](https://platform.claude.com/docs/en/models/opus-4-6/overview).
* The [effort parameter](https://platform.claude.com/docs/en/build-with-claude/effort) no longer requires a beta header and now supports Claude Opus 4.6. Effort replaces `budget_tokens` for controlling thinking depth on new models.
* We’ve launched the [compaction API](https://platform.claude.com/docs/en/build-with-claude/compaction-threshold) in beta, providing server-side context summarization for effectively infinite conversations. Available on Opus 4.6.
* We’ve introduced [data residency controls](https://platform.claude.com/docs/en/manage-claude/data-residency), allowing you to specify where model inference runs with the `inference_geo` parameter. US-only inference is available at 1.1x pricing for models released after February 1, 2026.
* The [1M token context window](https://platform.claude.com/docs/en/build-with-claude/context-windows) is now available in beta for Claude Opus 4.6, in addition to Sonnet 4.5 and Sonnet 4. [Long context pricing](https://platform.claude.com/docs/en/about-claude/pricing#long-context-pricing) applies to requests exceeding 200k input tokens.
* [Fine-grained tool streaming](https://platform.claude.com/docs/en/agents-and-tools/tool-use/fine-grained-tool-streaming) no longer requires a beta header on any model or platform.

### January 29, 2026

* [Structured outputs](https://platform.claude.com/docs/en/build-with-claude/structured-outputs) are out of beta on the Claude API for Claude Sonnet 4.5, Claude Opus 4.5, and Claude Haiku 4.5. This release includes expanded schema support, improved grammar compilation latency, and a simplified integration path with no beta header required. The `output_format` parameter has moved to `output_config.format`. Existing beta users can continue using the beta header during the transition period. Structured outputs remain in beta on Amazon Bedrock and Microsoft Foundry.

### January 12, 2026

* `console.anthropic.com` now redirects to `platform.claude.com`. The Claude Console has moved to its new home as part of our Claude brand consolidation. Existing bookmarks and links will continue working through an automatic redirect. For more details, see the [September 16, 2025 announcement](https://platform.claude.com/docs/en/release-notes/overview#september-16-2025).

### January 5, 2026

* We’ve retired the Claude Opus 3 model (`claude-3-opus-20240229`). All requests to this model will now return an error. We recommend upgrading to [Claude Opus 4.5](https://platform.claude.com/docs/en/models/overview#latest-models-comparison), which offers significantly improved intelligence at a third of the cost. Researchers can request ongoing access to Claude Opus 3 on the API through the [External Researcher Access Program](https://support.claude.com/en/articles/9125743-what-is-the-external-researcher-access-program).

### December 19, 2025

* We announced the deprecation of the Claude Haiku 3.5 model. Read more in [Model deprecations](https://platform.claude.com/docs/en/about-claude/model-deprecations).

### December 4, 2025

* [Structured outputs](https://platform.claude.com/docs/en/build-with-claude/structured-outputs) now support Claude Haiku 4.5.

### November 24, 2025

* We’ve [launched Claude Opus 4.5](https://www.anthropic.com/news/claude-opus-4-5), our most intelligent model combining maximum capability with practical performance. Ideal for complex specialized tasks, professional software engineering, and advanced agents. Features step-change improvements in vision, coding, and computer use at a more accessible price point than previous Opus models. Learn more in [Models overview](https://platform.claude.com/docs/en/models/overview).
* We’ve launched [programmatic tool calling](https://platform.claude.com/docs/en/agents-and-tools/tool-use/programmatic-tool-calling) in beta, allowing Claude to call tools from within code execution to reduce latency and token usage in multi-tool workflows.
* We’ve launched the [tool search tool](https://platform.claude.com/docs/en/agents-and-tools/tool-use/tool-search-tool) in beta, enabling Claude to dynamically discover and load tools on demand from large tool catalogs.
* We’ve launched the [effort parameter](https://platform.claude.com/docs/en/build-with-claude/effort) in beta for Claude Opus 4.5, allowing you to control token usage by trading off between response thoroughness and efficiency.
* We’ve added [client-side compaction](https://platform.claude.com/docs/en/build-with-claude/context-editing#client-side-compaction-sdk) to our Python and TypeScript SDKs, automatically managing conversation context through summarization when using `tool_runner`.

### November 21, 2025

* Search result content blocks are now available on Amazon Bedrock with no beta header required. Learn more in [Search results](https://platform.claude.com/docs/en/build-with-claude/search-results).

### November 19, 2025

* We’ve launched a **new documentation platform** at [platform.claude.com/docs](https://platform.claude.com/docs). Our documentation now lives side by side with the Claude Console, providing a unified developer experience. The previous docs site at docs.claude.com will redirect to the new location.

### November 18, 2025

* We’ve launched **Claude in Microsoft Foundry**, bringing Claude models to Azure customers with Azure billing and OAuth authentication. Access the full Messages API including extended thinking, prompt caching (5-minute and 1-hour), PDF support, Files API, Agent Skills, and tool use. Learn more in [Claude in Microsoft Foundry](https://platform.claude.com/docs/en/build-with-claude/claude-in-microsoft-foundry).

### November 14, 2025

* We’ve launched [structured outputs](https://platform.claude.com/docs/en/build-with-claude/structured-outputs) in beta, providing guaranteed schema conformance for Claude’s responses. Use JSON outputs for structured data responses or strict tool use for validated tool inputs. Available for Claude Sonnet 4.5 and Claude Opus 4.1. To enable, use the beta header `structured-outputs-2025-11-13`.

### October 28, 2025

* We announced the deprecation of the Claude Sonnet 3.7 model. Read more in [Model deprecations](https://platform.claude.com/docs/en/about-claude/model-deprecations).
* We’ve retired the Claude Sonnet 3.5 models. All requests to these models will now return an error.
* We’ve expanded context editing with thinking block clearing (`clear_thinking_20251015`), enabling automatic management of thinking blocks. Learn more in [Context editing](https://platform.claude.com/docs/en/build-with-claude/context-editing).

### October 16, 2025

* We’ve [launched Agent Skills](https://www.anthropic.com/engineering/equipping-agents-for-the-real-world-with-agent-skills) (`skills-2025-10-02` beta), a new way to extend Claude’s capabilities. Skills are organized folders of instructions, scripts, and resources that Claude loads dynamically to perform specialized tasks. The initial release includes:

  * **Anthropic-managed Skills:** Prebuilt Skills for working with PowerPoint (.pptx), Excel (.xlsx), Word (.docx), and PDF files.
  * **Custom Skills:** Upload your own Skills through the Skills API (`/v1/skills` endpoints) to package domain expertise and organizational workflows.
  * Skills require the [code execution tool](https://platform.claude.com/docs/en/agents-and-tools/tool-use/code-execution-tool) to be enabled.
  * Learn more in [Agent Skills](https://platform.claude.com/docs/en/agents-and-tools/agent-skills/overview) and the [Create Skill](https://platform.claude.com/docs/en/api/skills/create) API reference.

### October 15, 2025

* We’ve [launched Claude Haiku 4.5](https://www.anthropic.com/news/claude-haiku-4-5), our fastest and most intelligent Haiku model with near-frontier performance. Ideal for real-time applications, high-volume processing, and cost-sensitive deployments requiring strong reasoning. Learn more in [Models overview](https://platform.claude.com/docs/en/models/overview).

### September 29, 2025

* We’ve launched [Claude Sonnet 4.5](https://www.anthropic.com/news/claude-sonnet-4-5), our best model for complex agents and coding, with the highest intelligence across most tasks. Learn more in [Models overview](https://platform.claude.com/docs/en/models/overview).
* We’ve introduced [global endpoint pricing](https://platform.claude.com/docs/en/about-claude/pricing#cloud-platform-pricing) for Amazon Bedrock and Vertex AI. Claude API pricing is unaffected.
* We’ve introduced a new stop reason `model_context_window_exceeded` that allows you to request the maximum possible tokens without calculating input size. Learn more in [Stop reasons and fallback](https://platform.claude.com/docs/en/build-with-claude/handling-stop-reasons).
* We’ve launched the memory tool in beta, enabling Claude to store and consult information across conversations. Learn more in [Memory tool](https://platform.claude.com/docs/en/agents-and-tools/tool-use/memory-tool).
* We’ve launched context editing in beta, providing strategies to automatically manage conversation context. The initial release supports clearing older tool results and calls when approaching token limits. Learn more in [Context editing](https://platform.claude.com/docs/en/build-with-claude/context-editing).

### September 17, 2025

* We’ve launched tool helpers in beta for the Python and TypeScript SDKs, simplifying tool creation and execution with type-safe input validation and a tool runner for automated tool handling in conversations. For details, see the documentation for the [Python SDK tool helpers](https://github.com/anthropics/anthropic-sdk-python/blob/main/tools.md) and the [TypeScript SDK tool helpers](https://github.com/anthropics/anthropic-sdk-typescript/blob/main/helpers.md#tool-helpers).

### September 16, 2025

* We’ve unified our developer offerings under the Claude brand. You should see updated naming and URLs across our platform and documentation, but **our developer interfaces will remain the same**. Here are some notable changes:

  * Anthropic Console ([console.anthropic.com](https://console.anthropic.com)) → Claude Console ([platform.claude.com](https://platform.claude.com)). The Claude Console will be available at both URLs until January 12, 2026. After that date, [console.anthropic.com](https://console.anthropic.com) will automatically redirect to [platform.claude.com](https://platform.claude.com).
  * Anthropic Docs ([docs.anthropic.com](https://docs.anthropic.com)) → Claude Docs ([docs.claude.com](https://docs.claude.com)).
  * Anthropic Help Center ([support.anthropic.com](https://support.anthropic.com)) → Claude Help Center ([support.claude.com](https://support.claude.com)).
  * API endpoints, headers, environment variables, and SDKs remain the same. Your existing integrations will continue working without any changes.

### September 10, 2025

* We’ve launched the web fetch tool in beta, allowing Claude to retrieve full content from specified webpages and PDF documents. Learn more in [Web fetch tool](https://platform.claude.com/docs/en/agents-and-tools/tool-use/web-fetch-tool).
* We’ve launched the [Claude Code Analytics API](https://platform.claude.com/docs/en/manage-claude/claude-code-analytics-api), enabling organizations to programmatically access daily aggregated usage metrics for Claude Code, including productivity metrics, tool usage statistics, and cost data.

### September 8, 2025

* We launched the [C# SDK](https://github.com/anthropics/anthropic-sdk-csharp) in beta.

### September 5, 2025

* We’ve launched [rate limit charts](https://platform.claude.com/docs/en/api/rate-limits#monitoring-your-rate-limits-in-the-console) in the Console [Usage](https://console.anthropic.com/settings/usage) page, allowing you to monitor your API rate limit usage and caching rates over time.

### September 3, 2025

* We’ve launched support for citable documents in client-side tool results. Learn more in [Handle tool calls](https://platform.claude.com/docs/en/agents-and-tools/tool-use/handle-tool-calls).

### September 2, 2025

* We’ve launched v2 of the [code execution tool](https://platform.claude.com/docs/en/agents-and-tools/tool-use/code-execution-tool) in beta, replacing the original Python-only tool with Bash command execution and direct file manipulation capabilities, including writing code in other languages.

### August 27, 2025

* We launched the [PHP SDK](https://github.com/anthropics/anthropic-sdk-php) in beta.

### August 26, 2025

* We’ve increased rate limits on the [1M token context window](https://platform.claude.com/docs/en/build-with-claude/context-windows) for Claude Sonnet 4 on the Claude API.
* The 1M token context window is now available on Vertex AI. For more information, see [Claude on Vertex AI](https://platform.claude.com/docs/en/build-with-claude/claude-models-on-google-cloud/google-managed).

### August 19, 2025

* Request IDs are now included directly in error response bodies alongside the existing `request-id` header. Learn more in [Error shapes](https://platform.claude.com/docs/en/api/errors#error-shapes).

### August 18, 2025

* We’ve released the [Usage and Cost API](https://platform.claude.com/docs/en/manage-claude/usage-cost-api), allowing administrators to programmatically monitor their organization’s usage and cost data.
* We’ve added a new endpoint to the Admin API for retrieving organization information. For details, see the [Organization Info Admin API reference](https://platform.claude.com/docs/en/api/beta/organization/retrieve).

### August 13, 2025

* We announced the deprecation of the Claude Sonnet 3.5 models (`claude-3-5-sonnet-20240620` and `claude-3-5-sonnet-20241022`). These models will be retired on October 28, 2025. We recommend migrating to Claude Sonnet 4.5 (`claude-sonnet-4-5-20250929`) for improved performance and capabilities. Read more in [Model deprecations](https://platform.claude.com/docs/en/about-claude/model-deprecations).
* The 1-hour cache duration for prompt caching no longer requires a beta header. Learn more in [1-hour cache duration](https://platform.claude.com/docs/en/build-with-claude/prompt-caching#1-hour-cache-duration).

### August 12, 2025

* We’ve launched beta support for a [1M token context window](https://platform.claude.com/docs/en/build-with-claude/context-windows) in Claude Sonnet 4 on the Claude API and Amazon Bedrock.

### August 11, 2025

* Some customers might encounter [429 (`rate_limit_error`) errors](https://platform.claude.com/docs/en/api/errors) following a sharp increase in API usage because of acceleration limits on the API. Previously, 529 (`overloaded_error`) errors would occur in similar scenarios.

### August 8, 2025

* Search result content blocks are out of beta on the Claude API and Vertex AI. This feature enables natural citations for RAG applications with proper source attribution. The beta header `search-results-2025-06-09` is no longer required. Learn more in [Search results](https://platform.claude.com/docs/en/build-with-claude/search-results).

### August 5, 2025

* We’ve launched [Claude Opus 4.1](https://www.anthropic.com/news/claude-opus-4-1), an incremental update to Claude Opus 4 with enhanced capabilities and performance improvements. On Opus 4.1, you can specify `temperature` or `top_p`, but not both. Learn more in [Models overview](https://platform.claude.com/docs/en/models/overview).

### July 28, 2025

* We’ve released `text_editor_20250728`, an updated text editor tool that fixes some issues from the previous versions and adds an optional `max_characters` parameter that allows you to control the truncation length when viewing large files.

### July 24, 2025

* We’ve increased [rate limits](https://platform.claude.com/docs/en/api/rate-limits) for Claude Opus 4 on the Claude API to give you more capacity to build and scale with Claude. For customers with [usage tier 1–4 rate limits](https://platform.claude.com/docs/en/api/rate-limits#rate-limits), these changes apply immediately to your account: no action needed.

### July 21, 2025

* We’ve retired the Claude 2.0, Claude 2.1, and Claude Sonnet 3 models. All requests to these models will now return an error. Read more in [Model deprecations](https://platform.claude.com/docs/en/about-claude/model-deprecations).

### July 17, 2025

* We’ve increased [rate limits](https://platform.claude.com/docs/en/api/rate-limits) for Claude Sonnet 4 on the Claude API to give you more capacity to build and scale with Claude. For customers with [usage tier 1–4 rate limits](https://platform.claude.com/docs/en/api/rate-limits#rate-limits), these changes apply immediately to your account: no action needed.

### July 3, 2025

* We’ve launched search result content blocks in beta, enabling natural citations for RAG applications. Tools can now return search results with proper source attribution, and Claude will automatically cite these sources in its responses, matching the citation quality of web search. This eliminates the need for document workarounds in custom knowledge base applications. Learn more in [Search results](https://platform.claude.com/docs/en/build-with-claude/search-results). To enable this feature, use the beta header `search-results-2025-06-09`.

### June 30, 2025

* We announced the deprecation of the Claude Opus 3 model. Read more in [Model deprecations](https://platform.claude.com/docs/en/about-claude/model-deprecations).

### June 23, 2025

* In the Console, users with the Developer role can now access the [Cost](https://console.anthropic.com/settings/cost) page. Previously, the Developer role allowed access to the [Usage](https://console.anthropic.com/settings/usage) page, but not the Cost page.

### June 11, 2025

* We’ve launched [fine-grained tool streaming](https://platform.claude.com/docs/en/agents-and-tools/tool-use/fine-grained-tool-streaming) in beta, a feature that enables Claude to stream tool use parameters without buffering or JSON validation. To enable fine-grained tool streaming, use the [beta header](https://platform.claude.com/docs/en/api/beta-headers) `fine-grained-tool-streaming-2025-05-14`.

### May 22, 2025

* We’ve launched [Claude Opus 4 and Claude Sonnet 4](https://www.anthropic.com/news/claude-4), our latest models with extended thinking capabilities. Learn more in [Models overview](https://platform.claude.com/docs/en/models/overview).
* The default behavior of [extended thinking](https://platform.claude.com/docs/en/build-with-claude/extended-thinking) in Claude 4 models returns a summary of Claude’s full thinking process, with the full thinking encrypted and returned in the `signature` field of `thinking` block output.
* We’ve launched [interleaved thinking](https://platform.claude.com/docs/en/build-with-claude/thinking/interleaved) in beta, a feature that enables Claude to think in between tool calls. To enable interleaved thinking, use the [beta header](https://platform.claude.com/docs/en/api/beta-headers) `interleaved-thinking-2025-05-14`.
* We’ve launched the [Files API](https://platform.claude.com/docs/en/build-with-claude/files) in beta, enabling you to upload files and reference them in the Messages API and code execution tool.
* We’ve launched the [code execution tool](https://platform.claude.com/docs/en/agents-and-tools/tool-use/code-execution-tool) in beta, a tool that enables Claude to run Python code in a secure, sandboxed environment.
* We’ve launched the [MCP connector](https://platform.claude.com/docs/en/agents-and-tools/mcp-connector) in beta, a feature that allows you to connect to remote MCP servers directly from the Messages API.
* To increase answer quality and decrease tool errors, we’ve changed the default value for the `top_p` [nucleus sampling](https://en.wikipedia.org/wiki/Top-p_sampling) parameter in the Messages API from 0.999 to 0.99 for all models. To revert this change, set `top_p` to 0.999. Additionally, when extended thinking is enabled, you can now set `top_p` to values between 0.95 and 1.
* Our [Go SDK](https://github.com/anthropics/anthropic-sdk-go) has moved from beta to its first stable release.
* We’ve added minute and hour level granularity to the [Usage](https://console.anthropic.com/settings/usage) page of Console alongside 429 error rates on the Usage page.

### May 21, 2025

* Our [Ruby SDK](https://github.com/anthropics/anthropic-sdk-ruby) has moved from beta to its first stable release.

### May 7, 2025

* We’ve launched a web search tool in the API, allowing Claude to access up-to-date information from the web. Learn more in [Web search tool](https://platform.claude.com/docs/en/agents-and-tools/tool-use/web-search-tool).

### May 1, 2025

* You must now specify cache control directly in the parent `content` block of `tool_result` and `document.source`. For backward compatibility, if the API detects cache control on the last block in `tool_result.content` or `document.source.content`, it will automatically apply that cache control to the parent block instead. Cache control on any other blocks within `tool_result.content` and `document.source.content` will result in a validation error.

### April 9, 2025

* We launched the [Ruby SDK](https://github.com/anthropics/anthropic-sdk-ruby) in beta.

### March 31, 2025

* Our [Java SDK](https://github.com/anthropics/anthropic-sdk-java) has moved from beta to its first stable release.
* We’ve moved our [Go SDK](https://github.com/anthropics/anthropic-sdk-go) from alpha to beta.

### February 27, 2025

* We’ve added URL source blocks for images and PDFs in the Messages API. You can now reference images and PDFs directly through a URL instead of having to base64-encode them. Learn more in [Vision](https://platform.claude.com/docs/en/build-with-claude/vision) and [PDF support](https://platform.claude.com/docs/en/build-with-claude/pdf-support).
* We’ve added support for a `none` option to the `tool_choice` parameter in the Messages API that prevents Claude from calling any tools. Additionally, you’re no longer required to provide any `tools` when including `tool_use` and `tool_result` blocks.
* We’ve launched an OpenAI-compatible API endpoint, allowing you to test Claude models by changing only your API key, base URL, and model name in existing OpenAI integrations. This compatibility layer supports core chat completions functionality. Learn more in [OpenAI SDK compatibility](https://platform.claude.com/docs/en/cli-sdks-libraries/libraries/openai-sdk).

### February 24, 2025

* We’ve launched [Claude Sonnet 3.7](https://www.anthropic.com/news/claude-3-7-sonnet), our most intelligent model yet. Claude Sonnet 3.7 can produce near-instant responses or show its extended thinking step-by-step. One model, two ways to think. Learn more about all Claude models in [Models overview](https://platform.claude.com/docs/en/models/overview).

* We’ve added vision support to Claude Haiku 3.5, enabling the model to analyze images.

* We’ve released a token-efficient tool use implementation, improving overall performance when using tools with Claude. Learn more in [Tool use with Claude](https://platform.claude.com/docs/en/agents-and-tools/tool-use/overview).

* We’ve changed the default temperature in the [Console](https://console.anthropic.com/workbench) for new prompts from 0 to 1 for consistency with the default temperature in the API. Existing saved prompts are unchanged.

* We’ve released updated versions of our tools that decouple the text editor and bash tools from the computer use system prompt:

  * `bash_20250124`: Same functionality as the previous version, but independent of computer use. Does not require a beta header.
  * `text_editor_20250124`: Same functionality as the previous version, but independent of computer use. Does not require a beta header.
  * `computer_20250124`: Updated computer use tool with new command options including `hold_key`, `left_mouse_down`, `left_mouse_up`, `scroll`, `triple_click`, and `wait`. This tool requires the `computer-use-2025-01-24` beta header.

  Learn more in [Tool use with Claude](https://platform.claude.com/docs/en/agents-and-tools/tool-use/overview).

### February 10, 2025

* We’ve added the `anthropic-organization-id` response header to all API responses. This header provides the organization ID associated with the API key used in the request.

### January 31, 2025

* We’ve moved our [Java SDK](https://github.com/anthropics/anthropic-sdk-java) from alpha to beta.

### January 23, 2025

* We’ve launched the citations capability in the API, allowing Claude to provide source attribution for information. Learn more in [Citations](https://platform.claude.com/docs/en/build-with-claude/citations).
* We’ve added support for plain text documents and custom content documents in the Messages API.

### January 21, 2025

* We announced the deprecation of the Claude 2, Claude 2.1, and Claude Sonnet 3 models. Read more in [Model deprecations](https://platform.claude.com/docs/en/about-claude/model-deprecations).

### January 15, 2025

* We’ve updated [prompt caching](https://platform.claude.com/docs/en/build-with-claude/prompt-caching) to be easier to use. Now, when you set a cache breakpoint, we’ll automatically read from your longest previously cached prefix.
* You can now prefill Claude’s response when using tools.

### January 10, 2025

* We’ve optimized support for [prompt caching in the Message Batches API](https://platform.claude.com/docs/en/build-with-claude/batch-processing#using-prompt-caching-with-message-batches) to improve cache hit rate.

### December 19, 2024

* We’ve added support for a [delete endpoint](https://platform.claude.com/docs/en/api/messages/batches/delete) in the Message Batches API.

### December 17, 2024

* The following features are now available in the Claude API without a beta header:

  * [Models API](https://platform.claude.com/docs/en/api/models/list): Query available models, validate model IDs, and resolve [model aliases](https://platform.claude.com/docs/en/about-claude/models/model-ids-and-versions) to their canonical model IDs.
  * [Message Batches API](https://platform.claude.com/docs/en/build-with-claude/batch-processing): Process large batches of messages asynchronously at 50 percent of the standard API cost.
  * [Token counting API](https://platform.claude.com/docs/en/build-with-claude/token-counting): Calculate token counts for messages before sending them to Claude.
  * [Prompt caching](https://platform.claude.com/docs/en/build-with-claude/prompt-caching): Reduce costs by up to 90 percent and latency by up to 80 percent by caching and reusing prompt content.
  * [PDF support](https://platform.claude.com/docs/en/build-with-claude/pdf-support): Process PDFs to analyze both text and visual content within documents.

* We also released new official SDKs:

  * [Java SDK](https://github.com/anthropics/anthropic-sdk-java) (alpha)
  * [Go SDK](https://github.com/anthropics/anthropic-sdk-go) (alpha)

### December 4, 2024

* We’ve added the ability to group by API key on the [Usage](https://console.anthropic.com/settings/usage) and [Cost](https://console.anthropic.com/settings/cost) pages of the [Developer Console](https://console.anthropic.com).
* We’ve added two new **Last used at** and **Cost** columns and the ability to sort by any column on the [API keys](https://platform.claude.com/settings/keys) page of the [Developer Console](https://platform.claude.com/).

### November 21, 2024

* We’ve released the [Admin API](https://platform.claude.com/docs/en/manage-claude/admin-api), allowing users to programmatically manage their organization’s resources.

### November 20, 2024

* We’ve updated our rate limits for the Messages API. We’ve replaced the tokens per minute rate limit with new input and output tokens per minute rate limits. Read more in [Rate limits](https://platform.claude.com/docs/en/api/rate-limits).
* We’ve added support for [tool use](https://platform.claude.com/docs/en/agents-and-tools/tool-use/overview) in the [Console Workbench](https://console.anthropic.com/workbench).

### November 13, 2024

* We’ve added PDF support for all Claude Sonnet 3.5 models. Read more in [PDF support](https://platform.claude.com/docs/en/build-with-claude/pdf-support).

### November 6, 2024

* We’ve retired the Claude 1 and Instant models. Read more in [Model deprecations](https://platform.claude.com/docs/en/about-claude/model-deprecations).

### November 4, 2024

* [Claude Haiku 3.5](https://www.anthropic.com/claude/haiku) is now available on the Claude API as a text-only model.

### November 1, 2024

* We’ve added PDF support for use with the new Claude Sonnet 3.5. Read more in [PDF support](https://platform.claude.com/docs/en/build-with-claude/pdf-support).
* We’ve also added token counting, which allows you to determine the total number of tokens in a Message prior to sending it to Claude. Read more in [Token counting](https://platform.claude.com/docs/en/build-with-claude/token-counting).

### October 22, 2024

* We’ve added Anthropic-defined computer use tools to our API for use with the new Claude Sonnet 3.5. Read more in [Computer use tool](https://platform.claude.com/docs/en/agents-and-tools/tool-use/computer-use-tool).
* Claude Sonnet 3.5, our most intelligent model yet, just got an upgrade and is now available on the Claude API. Read more in the [Claude Sonnet documentation](https://www.anthropic.com/claude/sonnet).

### October 8, 2024

* The Message Batches API is now available in beta. Process large batches of queries asynchronously in the Claude API for 50 percent less cost. Read more in [Batch processing](https://platform.claude.com/docs/en/build-with-claude/batch-processing).
* We’ve loosened restrictions on the ordering of `user`/`assistant` turns in our Messages API. Consecutive `user`/`assistant` messages will be combined into a single message instead of erroring, and we no longer require the first input message to be a `user` message.
* We’ve deprecated the Build and Scale plans in favor of a standard feature suite (formerly referred to as Build), along with additional features that are available through sales. Read more in our [API pricing information](https://claude.com/platform/api).

### October 3, 2024

* We’ve added the ability to disable parallel tool use in the API. Set `disable_parallel_tool_use: true` in the `tool_choice` field to ensure that Claude uses at most one tool. Read more in [Parallel tool use](https://platform.claude.com/docs/en/agents-and-tools/tool-use/parallel-tool-use).

### September 10, 2024

* We’ve added Workspaces to the [Developer Console](https://console.anthropic.com). Workspaces allow you to set custom spend or rate limits, group API keys, track usage by project, and control access with user roles. Read more in our [Workspaces blog post](https://www.anthropic.com/news/workspaces).

### September 4, 2024

* We announced the deprecation of the Claude 1 models. Read more in [Model deprecations](https://platform.claude.com/docs/en/about-claude/model-deprecations).

### August 22, 2024

* We’ve added support for usage of the SDK in browsers by returning CORS headers in the API responses. Set `dangerouslyAllowBrowser: true` in the SDK instantiation to enable this feature.

### August 19, 2024

* Outputs of 8,192 tokens on Claude Sonnet 3.5 are out of beta and no longer require the `max-tokens-3-5-sonnet-2024-07-15` header.

### August 14, 2024

* [Prompt caching](https://platform.claude.com/docs/en/build-with-claude/prompt-caching) is now available as a beta feature in the Claude API. Cache and reuse prompts to reduce latency by up to 80 percent and costs by up to 90 percent.

### July 15, 2024

* Generate outputs up to 8,192 tokens in length from Claude Sonnet 3.5 with the new `anthropic-beta: max-tokens-3-5-sonnet-2024-07-15` header.

### July 9, 2024

* Automatically generate test cases for your prompts using Claude in the [Developer Console](https://console.anthropic.com).
* Compare the outputs from different prompts side by side in the new output comparison mode in the [Developer Console](https://console.anthropic.com).

### June 27, 2024

* View API usage and billing broken down by dollar amount, token count, and API keys in the new [Usage](https://console.anthropic.com/settings/usage) and [Cost](https://console.anthropic.com/settings/cost) tabs in the [Developer Console](https://console.anthropic.com).
* View your current API rate limits in the new [Rate Limits tab](https://console.anthropic.com/settings/limits) in the [Developer Console](https://console.anthropic.com).

### June 20, 2024

* [Claude Sonnet 3.5](https://www.anthropic.com/news/claude-3-5-sonnet), our most intelligent model yet, is now available across the Claude API, Amazon Bedrock, and Vertex AI.

### May 30, 2024

* [Tool use](https://platform.claude.com/docs/en/agents-and-tools/tool-use/overview) is out of beta across the Claude API, Amazon Bedrock, and Vertex AI, with no beta header required.

### May 10, 2024

* Our prompt generator tool is now available in the [Developer Console](https://console.anthropic.com). The prompt generator helps you guide Claude to generate high-quality prompts tailored to your specific tasks. Read more in our [prompt generator blog post](https://www.anthropic.com/news/prompt-generator).
